---
title: Enterprise Frontier Safeguards
url: https://platform.claude.com/docs/en/manage-claude/enterprise-frontier-safeguards/overview
description: Zero Data Retention (ZDR) for eligible organizations that use Claude's most capable models, with Sealed Safety Data in your own cloud account.
---

<Warning>
  Enterprise Frontier Safeguards is in beta. It’s available under your agreement with Anthropic, such as the Internal use only terms, the [Commercial Terms of Service](https://www.anthropic.com/legal/commercial-terms), and the [Service Specific Terms](https://www.anthropic.com/legal/service-specific-terms).
</Warning>

Enterprise Frontier Safeguards (EFS) is [Zero Data Retention (ZDR)](https://platform.claude.com/docs/en/manage-claude/api-and-data-retention) for eligible organizations that use [Claude’s most capable models](https://platform.claude.com/docs/en/manage-claude/api-and-data-retention#model-specific-data-retention-requirements), such as Claude Fable 5.2. Anthropic doesn’t retain your prompts and responses. [Sealed Safety Data](https://platform.claude.com/docs/en/manage-claude/enterprise-frontier-safeguards/faq#glossary) is written to storage that you own. EFS requires your own bucket. A workspace on [Anthropic-managed storage](https://platform.claude.com/docs/en/manage-claude/enterprise-frontier-safeguards/faq#glossary) isn’t on EFS, because Anthropic stores encrypted copies of that workspace’s prompts and responses.

Use EFS when you want Claude’s most capable models but need to keep your Sealed Safety Data in your own cloud account. With EFS, people at your organization, not reviewers at Anthropic, review [Safety Cases](https://platform.claude.com/docs/en/manage-claude/enterprise-frontier-safeguards/flagged-cases). EFS includes both:

* [Customer-owned storage](https://platform.claude.com/docs/en/manage-claude/enterprise-frontier-safeguards/customer-owned-storage): A bucket that receives your Sealed Safety Data (prompts, responses, and model reasoning, encrypted in Anthropic’s format). Your team can’t read Sealed Safety Data, even in your own bucket.
* [Your team reviews Safety Cases](https://platform.claude.com/docs/en/manage-claude/enterprise-frontier-safeguards/flagged-cases): Anthropic Human Review is always off, so your own team reviews flagged cases that automated safety monitoring finds.

<Frame>
  ![EFS, Anthropic managed, and Legacy ZDR compared. Enterprise Data Controls covers review and the key on Anthropic managed.](https://platform.claude.com/docs/images/efs-how-it-works-enterprise-data-controls.svg)

  * The three cards
    * Enterprise Frontier Safeguards
      * ZDR
    * Anthropic managed
      * Default
    * Legacy ZDR
  * How the cards differ
    * Models
      * Claude's most capable models
      * Claude's most capable models
      * Limited model and capability access
    * Checked by
      * Automated safety monitoring, run by Anthropic
      * Automated safety monitoring, run by Anthropic
      * No automated safety monitoring
    * Sealed Safety Data Stored in
      * Your bucket In your cloud account
      * Anthropic-managed storage
      * Not retained
    * Who reviews Safety Cases
      * Your team
      * Enterprise Data Controls
      * A small, specialized team at Anthropic or your team
    * Encrypted using
      * Your key (Recommended) or Anthropic-managed key
      * Anthropic-managed key or your key
</Frame>

Claude Opus 5.6 requires 30-day data retention unless your organization qualifies to use it with ZDR. If you’re eligible for EFS, you can use EFS for this model. With a [Legacy ZDR arrangement](https://platform.claude.com/docs/en/manage-claude/api-and-data-retention#zero-data-retention-zdr-scope), you might not need to. Check whether you can [use Claude Opus 5.6 under Legacy ZDR](https://platform.claude.com/docs/en/manage-claude/api-and-data-retention#legacy-zdr-eligibility).

Amazon Bedrock differs. There, EFS might not write this model’s data to your bucket, and eligible customers can [qualify for ZDR on this model without one](https://platform.claude.com/docs/en/build-with-claude/claude-on-amazon-bedrock-legacy#data-retention).

Claude Models on Google Cloud (Google managed) also differs. There, EFS might not write Claude Opus 5.6 data to your bucket, and [eligible customers](https://platform.claude.com/docs/en/manage-claude/api-and-data-retention#legacy-zdr-eligibility) can qualify for ZDR on this model without a bucket. Even if you have a bucket, ask your Anthropic account team to confirm ZDR for this model before you rely on it.

Anthropic doesn’t charge for EFS, and EFS doesn’t change model behavior, API pricing, or rate limits. Your cloud provider bills you for your storage as usual, including reads, writes, and data egress.

EFS covers requests to the Messages API in a workspace configured for EFS regardless of model. It does not cover data that Claude Platform features store for their own use, even within a Messages API request. Examples are code execution containers, Files API uploads, Batch API results, and Claude Managed Agents sessions. See [Data and retention](https://platform.claude.com/docs/en/manage-claude/enterprise-frontier-safeguards/faq#data-and-retention) in the FAQ.

<Warning>
  EFS is not a [HIPAA-eligible service](https://platform.claude.com/docs/en/manage-claude/api-and-data-retention#hipaa-readiness) and is not covered under your Business Associate Agreement (BAA). Do not send protected health information (PHI) to a workspace that uses EFS.
</Warning>

## Get access

On Claude Platform, accepting the terms gives access to EFS only to organizations that [don’t process protected health information (PHI)](https://platform.claude.com/docs/en/manage-claude/enterprise-frontier-safeguards/setup-console#phi). A Business Associate Agreement (BAA) with Anthropic doesn’t change that. With one, EFS is not currently available on Claude Models on Google Cloud (Google managed) or Amazon Bedrock.

If your company has both a Business Associate Agreement (BAA) with Anthropic and Legacy Zero Data Retention (ZDR), [use EFS in a new organization](https://platform.claude.com/docs/en/manage-claude/enterprise-frontier-safeguards/setup-console#baa). Don’t confirm that your current organization is free of PHI, either in the Verification Portal or through your account team.

To get EFS for your organization’s own use, follow these steps:

1. If the [Programs](https://platform.claude.com/settings/programs) page in the Claude Console doesn’t show **Enterprise Frontier Safeguards**, [apply for Enterprise Frontier Safeguards](https://platform.claude.com/docs/en/manage-claude/enterprise-frontier-safeguards/apply).
2. Once Anthropic confirms that your organization is eligible, an Organization Admin accepts the terms from the [Programs](https://platform.claude.com/settings/programs) page in the Claude Console.
3. To set up EFS, follow the [EFS setup guide for your platform](https://platform.claude.com/docs/en/manage-claude/enterprise-frontier-safeguards/setup-console).

On [Claude Models on Google Cloud (Google managed)](https://platform.claude.com/docs/en/manage-claude/enterprise-frontier-safeguards/setup-google-cloud-agent-platform), you get access through your Anthropic account team.

On Amazon Bedrock, you get access through AWS. See [Enterprise Frontier Safeguards on Amazon Bedrock](https://platform.claude.com/docs/en/manage-claude/enterprise-frontier-safeguards/setup-amazon-bedrock).

To offer EFS to your own customers, start with [Offer Enterprise Frontier Safeguards to your customers](https://platform.claude.com/docs/en/manage-claude/enterprise-frontier-safeguards/platforms).

## On Claude Platform, EFS applies to a whole workspace

Once EFS takes effect for a workspace, it applies to every request to every model in that workspace, including models that don’t require data retention.

To use EFS for only some traffic, use separate workspaces. The [Developer API key](https://platform.claude.com/docs/en/manage-claude/workspaces#api-keys-and-resource-scoping) or workspace ID that you send determines which workspace a request uses. A new workspace leaves your existing workspaces and their Developer API keys as they are.

## Enterprise Data Controls

On Claude Platform, accepting the [EFS and Enterprise Data Controls terms](https://platform.claude.com/docs/en/manage-claude/enterprise-frontier-safeguards/setup-console#get-access) gives you both. With Enterprise Data Controls, you can [use a customer-managed key](https://platform.claude.com/docs/en/manage-claude/enterprise-frontier-safeguards/customer-managed-keys) or [turn off Anthropic Human Review](https://platform.claude.com/docs/en/manage-claude/enterprise-frontier-safeguards/human-review-and-access-transparency#turn-off-anthropic-human-review) on Anthropic-managed storage. Either one can turn on [Access Transparency](https://platform.claude.com/docs/en/manage-claude/enterprise-frontier-safeguards/human-review-and-access-transparency#check-access-transparency).

## See also

<CardGroup cols={2}>
  <Card title="Set up customer-owned storage" icon="database" href="https://platform.claude.com/docs/en/manage-claude/enterprise-frontier-safeguards/external-storage">
    Keep your Sealed Safety Data in storage in your own cloud account.
  </Card>

  <Card title="Review Safety Cases" icon="file" href="https://platform.claude.com/docs/en/manage-claude/enterprise-frontier-safeguards/flagged-cases">
    Receive, investigate, and respond to the Safety Cases that Anthropic sends.
  </Card>

  <Card title="Use a customer-managed key" icon="lock" href="https://platform.claude.com/docs/en/manage-claude/enterprise-frontier-safeguards/customer-managed-keys">
    Encrypt your data using a key you hold in your own key management service, with EFS or with Anthropic-managed storage.
  </Card>

  <Card title="Use the Cyber Verification Program" icon="shield" href="https://platform.claude.com/docs/en/manage-claude/enterprise-frontier-safeguards/cyber-verification-program">
    Find where the program works with EFS, and what it needs.
  </Card>
</CardGroup>

## Next steps

<CardGroup cols={2}>
  <Card title="Setup guide" icon="settings" href="https://platform.claude.com/docs/en/manage-claude/enterprise-frontier-safeguards/setup-console">
    Get access and set up EFS on the platform you use.
  </Card>

  <Card title="Enterprise Frontier Safeguards FAQ" icon="book" href="https://platform.claude.com/docs/en/manage-claude/enterprise-frontier-safeguards/faq">
    Answers to common questions about EFS.
  </Card>
</CardGroup>