---
title: Apply for Enterprise Frontier Safeguards
url: https://platform.claude.com/docs/en/manage-claude/enterprise-frontier-safeguards/apply
description: Apply for Enterprise Frontier Safeguards and Enterprise Data Controls, or for an exemption to use Covered Models under Legacy zero data retention, in one application.
---

Only companies that Anthropic approves can turn on [Enterprise Frontier Safeguards](https://platform.claude.com/docs/en/manage-claude/enterprise-frontier-safeguards/overview) (EFS). If a software vendor asked you to apply, follow [Apply from a vendor’s link](https://platform.claude.com/docs/en/manage-claude/enterprise-frontier-safeguards/apply-from-a-link) instead of this page.

<Where cloud="aws_bedrock" label="Amazon Bedrock">

On Amazon Bedrock, you get access through AWS. To start, see [Enterprise Frontier Safeguards on Amazon Bedrock](https://platform.claude.com/docs/en/manage-claude/enterprise-frontier-safeguards/setup-amazon-bedrock).

</Where>

<Where cloud="google_vertex_ai" label="Claude Models on Google Cloud (Google managed)">

On Claude Models on Google Cloud (Google managed), you get access through your Anthropic account team. If you don’t have an account team, contact the [Anthropic sales team](https://claude.com/contact-sales). Before you contact them, read [Enterprise Frontier Safeguards on Claude Models on Google Cloud (Google managed)](https://platform.claude.com/docs/en/manage-claude/enterprise-frontier-safeguards/setup-google-cloud-agent-platform).

</Where>

<Where cloud="claude aws gcp" label="Claude Platform or Claude Platform on AWS or Claude Models on Google Cloud (Anthropic managed)">

To get approved, apply in the Verification Portal, Anthropic’s site for applying to programs. The program is for established organizations that Anthropic can verify from public records. Review can take several weeks.

On Claude Platform, the application also covers [Enterprise Data Controls](https://platform.claude.com/docs/en/manage-claude/enterprise-frontier-safeguards/overview#enterprise-data-controls). For an organization that already has [Legacy zero data retention (Legacy ZDR)](https://platform.claude.com/docs/en/manage-claude/enterprise-frontier-safeguards/faq#glossary), it also covers a [data retention exemption](https://platform.claude.com/docs/en/manage-claude/enterprise-frontier-safeguards/apply#exemption) for [Covered Models](https://platform.claude.com/docs/en/manage-claude/api-and-data-retention#model-specific-data-retention-requirements), the models that require data retention.

If the Claude Console’s [Programs](https://platform.claude.com/settings/programs) page shows **Enterprise Frontier Safeguards**, your company is already eligible. Go to [step 5, Finish setup](https://platform.claude.com/docs/en/manage-claude/enterprise-frontier-safeguards/apply#accept-the-terms).

<Warning>
  Enterprise Frontier Safeguards is in beta. It’s available under your agreement with Anthropic, such as the Internal use only terms, the [Commercial Terms of Service](https://www.anthropic.com/legal/commercial-terms), and the [Service Specific Terms](https://www.anthropic.com/legal/service-specific-terms).
</Warning>

## Choose the organization that applies

Apply once for your whole company, from the organization where you plan to use EFS or the exemption. If your company already applied, don’t apply again. Each government agency applies separately.

<Where cloud="claude" label="Claude Platform">

You can link your other Claude organizations after approval. If your company serves customers from a separate organization, apply from that one and link your internal organization after approval. Until then, don’t open the portal from the internal organization, because that can block the link, as [Get Enterprise Frontier Safeguards for your internal organization](https://platform.claude.com/docs/en/manage-claude/enterprise-frontier-safeguards/platforms-internal-organization) explains.

</Where>

<Where cloud="aws gcp" label="Claude Platform on AWS or Claude Models on Google Cloud (Anthropic managed)">

If your company serves customers from a separate organization, apply from that organization instead. To use EFS in your internal organization, contact your account team instead of opening the portal from it.

</Where>

## Before you begin

To apply, you need the following:

<Where cloud="claude" label="Claude Platform">

* The Organization Admin role in the organization that applies (an individual account can’t apply)
* The Organization Admin role in each organization already linked to it in the portal
* A sign-in with a work email address on your company’s domain

</Where>

<Where cloud="aws" label="Claude Platform on AWS">

* The Admin role in the Claude Console, which you select when you sign in from the AWS Console
* The Organization Admin role in each Claude organization that your company already linked in the portal

</Where>

<Where cloud="gcp" label="Claude Models on Google Cloud (Anthropic managed)">

* [`roles/claude.admin`](https://platform.claude.com/docs/en/build-with-claude/claude-models-on-google-cloud/anthropic-managed#using-the-claude-console) on the Google Cloud project whose Claude organization applies, which lets you open the Console from Google Cloud
* The Organization Admin role in each Claude organization that your company already linked in the portal

</Where>

## 1. Check the limits

The portal can accept an application from an organization that can’t use what it applies for, so check the limits first.

### Limits of EFS and Enterprise Data Controls

* EFS is for your organization’s internal use only, unless Anthropic approves your company to [offer EFS to your customers](https://platform.claude.com/docs/en/manage-claude/enterprise-frontier-safeguards/platforms).
* An organization with [HIPAA readiness](https://platform.claude.com/docs/en/manage-claude/api-and-data-retention#hipaa-readiness) turned on can’t get EFS.
* You can’t combine EFS with some Anthropic access programs, so tell your Anthropic account team or [Anthropic support](https://support.claude.com/en/articles/9015913-how-to-get-support) which programs your organizations use. You can combine it with the [Cyber Verification Program](https://platform.claude.com/docs/en/manage-claude/enterprise-frontier-safeguards/cyber-verification-program).

On Claude Platform, accepting the terms gives access to EFS only to organizations that [don’t process protected health information (PHI)](https://platform.claude.com/docs/en/manage-claude/enterprise-frontier-safeguards/setup-console#phi). A Business Associate Agreement (BAA) with Anthropic doesn’t change that. With one, EFS is not currently available on Claude Models on Google Cloud (Google managed) or Amazon Bedrock.

If your company has both a Business Associate Agreement (BAA) with Anthropic and Legacy Zero Data Retention (ZDR), [use EFS in a new organization](https://platform.claude.com/docs/en/manage-claude/enterprise-frontier-safeguards/setup-console#baa). Don’t confirm that your current organization is free of PHI, either in the Verification Portal or through your account team.

<Where cloud="aws gcp" label="Claude Platform on AWS or Claude Models on Google Cloud (Anthropic managed)">

The same limit on PHI applies on Claude Platform on AWS and Claude Models on Google Cloud (Anthropic managed).

</Where>

You can still apply if people outside your company use a product that you built on Claude. If those people prompt the model and get open-ended responses, the product is a [promptable offering](https://platform.claude.com/docs/en/manage-claude/user-profiles/promptable-offerings). For EFS, the application covers your internal use, and the rest depends on the product:

* **Not a promptable offering:** The application covers it. To set up EFS, [use one user profile for your whole application](https://platform.claude.com/docs/en/manage-claude/enterprise-frontier-safeguards/platforms-whole-application).
* **Promptable offering:** The application doesn’t cover it. Unless Anthropic lets you [check eligibility yourself](https://platform.claude.com/docs/en/manage-claude/enterprise-frontier-safeguards/platforms#confirm-eligibility), each of your customers needs to [apply for EFS](https://platform.claude.com/docs/en/manage-claude/enterprise-frontier-safeguards/platforms-onboard#customers-who-apply) or [apply for Legacy ZDR](https://platform.claude.com/docs/en/manage-claude/user-profiles/end-customer-applications).

### Limits of the data retention exemption

With the exemption, an organization that already has Legacy ZDR can use supported Covered Models under Legacy ZDR. These limits apply:

* It doesn’t turn Legacy ZDR on.
* It covers only organizations that are for internal use and don’t have HIPAA readiness turned on.
* When it comes from this application, it doesn’t cover [Cyber Verification Program requests](https://platform.claude.com/docs/en/manage-claude/enterprise-frontier-safeguards/cyber-verification-program#legacy-zdr).

The exemption doesn’t cover products for people outside your company, promptable offering or not, because they count as **Customer use**. You can’t undo that setting yourself once the product’s organization gets it in [step 5, Finish setup](https://platform.claude.com/docs/en/manage-claude/enterprise-frontier-safeguards/apply#accept-the-terms). To use supported Covered Models under Legacy ZDR in such a product, choose one of these routes before then:

* **[Accept separate terms](https://platform.claude.com/docs/en/manage-claude/user-profiles/check-eligibility#accept-the-terms):** After approval, the portal offers them once an organization is set to **Customer use**. With a promptable offering, give this access only to eligible customers.
* **Ask for the same access without the terms:** This route is only for companies with no promptable offering. Ask your account team or [contact support](https://support.claude.com/en/articles/9015913-how-to-get-support).

## 2. Gather your company’s details

Most answers come from other teams, so ask them early.

| Who has it | What to collect |
| ----- | ----- |
| You | Government ID and a selfie, if you haven’t verified your identity in the portal |
| Legal | Legal name and addresses<br />Registration country, number, and date<br />Majority owner, with any record of ownership |
| Finance | At least one publicly available figure (revenue, valuation, funding raised, or number of employees), with its source |
| Cloud admins | IDs of your other Claude organizations, AWS accounts, Google Cloud projects, and Azure subscriptions that use Claude (project numbers for Google Cloud) |
| Product | Whether people outside your company use a product that you built on Claude<br />Whether they can prompt the model<br />A link to the product, with a short description |
| Security | A security contact who is reachable 24/7 |

<Where cloud="claude" label="Claude Platform">

The security contact has to be on your email domain.

</Where>

### Public bodies and universities

Universities and public bodies, such as government agencies, give different details:

| Type | Also collect | You can skip |
| ----- | ----- | ----- |
| Public body | Government web page that names you | Finance figure<br />Majority owner<br />Registration details |
| Private university | Accreditation ID | Registration number |
| Public university | Accreditation ID<br />Government web page that names you | Finance figure<br />Majority owner<br />Registration number |

A separate legal entity, or a government-owned or controlled lab, enterprise, or fund, still gives its registration details.

If the portal asks your government agency for a business check, ask your account team or [contact support](https://support.claude.com/en/articles/9015913-how-to-get-support) before you start it.

## 3. Submit the application

When you link a cloud account in the application, the portal can ask whether it’s for [internal use or customer use](https://platform.claude.com/docs/en/manage-claude/enterprise-frontier-safeguards/setup-console#accept-the-terms-steps). Changing that answer later can take a support request.

To submit the application, follow these steps:

<Where cloud="claude" label="Claude Platform">

1. Open the [Enterprise Frontier Safeguards application](https://portal.anthropic.com/programs/efs-application) and sign in with your Console account. If you create an account, select **Company or organization**.
2. Select the organization that applies.
3. Click **Start application** and follow the prompts.

</Where>

<Where cloud="aws gcp" label="Claude Platform on AWS or Claude Models on Google Cloud (Anthropic managed)">

1. On the Console’s [Grants or Programs](https://platform.claude.com/settings/grants) page, click **Open Verification Portal**. You can sign in to the portal only from the Console.
2. Sign in and click **Apply** on the **Enterprise Frontier Safeguards** card.
3. Click **Start application** and follow the prompts.

</Where>

If the portal shows a button such as **Set up organizations** or **Accept terms** in place of the application, your company is already eligible. Go to [step 5, Finish setup](https://platform.claude.com/docs/en/manage-claude/enterprise-frontier-safeguards/apply#accept-the-terms).

After you submit, the application’s page shows **In review**. If a message says instead that your organization isn’t eligible yet, the portal didn’t send the application, so no decision follows.

## 4. Wait for the decision

The application’s page shows when to expect a decision and anything that you need to answer or try again.

Two things matter while you wait:

* If you plan to accept the EFS terms, prepare for the [program requirements](https://platform.claude.com/docs/en/manage-claude/enterprise-frontier-safeguards/setup-console#program-requirements), which can take time to meet.
* Unless your organization already has an exemption, you can use Covered Models only with data retention. With Legacy ZDR, you can [turn on 30-day retention for a workspace](https://platform.claude.com/docs/en/manage-claude/api-and-data-retention#enable-30-day-retention-for-a-workspace), where Anthropic retains prompts and responses. That setting stays on after approval until you change it on the Console’s [Data retention](https://platform.claude.com/data-controls/retention) page.

Anthropic emails you the decision<Where cloud="aws gcp" label="Claude Platform on AWS or Claude Models on Google Cloud (Anthropic managed)">, but the email might not reach you, so check the portal too</Where>. Your next step depends on what the page shows:

| What you see | What to do |
| ----- | ----- |
| **Approved**, with **Finish setup** | Go to [step 5, Finish setup](https://platform.claude.com/docs/en/manage-claude/enterprise-frontier-safeguards/apply#accept-the-terms). |
| **You’re approved**, with **Set up organizations** | The EFS terms aren’t open to your company. Where Legacy ZDR applies, you can still get the data retention exemption in [step 5, Finish setup](https://platform.claude.com/docs/en/manage-claude/enterprise-frontier-safeguards/apply#accept-the-terms).<br />For EFS, click **Contact support**. |
| **Setup isn’t open for this organization yet** | You’re approved, but this organization can’t accept the terms. Click **Contact support**. |
| **Not eligible yet** | Anthropic didn’t approve the application, or the approval ended. If the page says when you can apply again, wait until then and click **Apply again**.<br />Otherwise, click **Contact support**. |

## 5. Finish setup

<Where cloud="claude" label="Claude Platform">

<Warning>
  You can’t undo some setup choices yourself, such as linking an organization or selecting **Customer use**.
</Warning>

</Where>

Approval makes your company eligible, but EFS isn’t on until you accept the terms and set up a workspace.

<Where cloud="claude" label="Claude Platform">

Before you start, read [Plan your setup](https://platform.claude.com/docs/en/manage-claude/enterprise-frontier-safeguards/setup-console#plan-your-setup) in the setup guide and decide the following:

* **Whether to accept the terms:** Accept them for EFS or Enterprise Data Controls. You don’t need them for the [data retention exemption](https://platform.claude.com/docs/en/manage-claude/enterprise-frontier-safeguards/apply#exemption), which eligible **Internal use** organizations get either way.
* **How each organization is used:** Answer by real use, with the setup guide’s definitions of [internal use and customer use](https://platform.claude.com/docs/en/manage-claude/enterprise-frontier-safeguards/setup-console#accept-the-terms-steps).
* **Which organizations to link or create:** An organization can’t use EFS until it’s linked to your company in the portal. If you pick a new one, the portal usually creates it as you accept the terms.

In the [Verification Portal](https://portal.anthropic.com), open **Enterprise Frontier Safeguards** under **Programs**. Click the setup button that it shows, such as **Finish setup**, and follow the prompts. They ask how each organization is used and whether it [processes PHI](https://platform.claude.com/docs/en/manage-claude/enterprise-frontier-safeguards/setup-console#phi). If they don’t offer to link an organization that you need and don’t say why, [contact support](https://support.claude.com/en/articles/9015913-how-to-get-support).

Stop at the terms and follow the section that fits what you decided.

</Where>

<Where cloud="aws gcp" label="Claude Platform on AWS or Claude Models on Google Cloud (Anthropic managed)">

The portal doesn’t ask how your organization is used, so ask your account team or [contact support](https://support.claude.com/en/articles/9015913-how-to-get-support) to set it to [internal use or customer use](https://platform.claude.com/docs/en/manage-claude/enterprise-frontier-safeguards/setup-console#accept-the-terms-steps). Then, follow the section that fits what you need.

</Where>

### Accept the EFS terms

<Where cloud="claude" label="Claude Platform">

One set of terms covers EFS and Enterprise Data Controls. You can’t undo accepting them yourself, so read [what getting access changes](https://platform.claude.com/docs/en/manage-claude/enterprise-frontier-safeguards/setup-console#what-getting-access-changes) for your linked organizations first. Confirm the program requirements and accept the terms.

When the Console’s [Programs](https://platform.claude.com/settings/programs) page shows **Configure**, you have access. Your next step depends on what you use:

* **EFS:** Go on to [Add cloud resources](https://platform.claude.com/docs/en/manage-claude/enterprise-frontier-safeguards/setup-console#add-cloud-resources) in the setup guide.
* **Only Enterprise Data Controls:** You don’t need your own storage bucket. See [Enterprise Data Controls](https://platform.claude.com/docs/en/manage-claude/enterprise-frontier-safeguards/overview#enterprise-data-controls) in the overview.

If the page doesn’t show **Configure**, check the cases at the end of the setup guide’s [Accept the terms](https://platform.claude.com/docs/en/manage-claude/enterprise-frontier-safeguards/setup-console#accept-the-terms-steps) section.

</Where>

<Where cloud="aws" label="Claude Platform on AWS">

To use EFS, follow [Set up Enterprise Frontier Safeguards on Claude Platform on AWS](https://platform.claude.com/docs/en/manage-claude/enterprise-frontier-safeguards/setup-claude-platform-on-aws).

</Where>

<Where cloud="gcp" label="Claude Models on Google Cloud (Anthropic managed)">

To use EFS, follow [Set up Enterprise Frontier Safeguards on Claude Models on Google Cloud (Anthropic managed)](https://platform.claude.com/docs/en/manage-claude/enterprise-frontier-safeguards/setup-claude-models-on-google-cloud-anthropic-managed).

</Where>

### Finish without the terms to get only the exemption

<Where cloud="claude" label="Claude Platform">

The eligible organizations that you marked **Internal use** get the [data retention exemption](https://platform.claude.com/docs/en/manage-claude/enterprise-frontier-safeguards/apply#exemption). If the portal shows the EFS terms, click **Finish without terms**, or **Cancel** if that button isn’t there. Both buttons keep the use that you marked, but neither creates a new organization. You can accept the terms later.

</Where>

<Where cloud="aws gcp" label="Claude Platform on AWS or Claude Models on Google Cloud (Anthropic managed)">

Once an eligible organization is set to internal use, it gets the [data retention exemption](https://platform.claude.com/docs/en/manage-claude/enterprise-frontier-safeguards/apply#exemption).

</Where>

To check, [send a request](https://platform.claude.com/docs/en/build-with-claude/working-with-messages) to a supported Covered Model from a Legacy ZDR workspace in an internal use organization. With the exemption, the request succeeds. Without it, the request fails with a [data retention error](https://platform.claude.com/docs/en/manage-claude/api-and-data-retention#model-specific-data-retention-requirements). A model that the exemption doesn’t support fails the same way.

</Where>