---
title: Apply from a vendor's link
url: https://platform.claude.com/docs/en/manage-claude/enterprise-frontier-safeguards/apply-from-a-link
description: Link your organization to a vendor and apply to Anthropic for zero data retention or Enterprise Frontier Safeguards on the requests that you send through its product.
---

This page is for you if your company uses Claude inside a software vendor’s product, such as a coding assistant or a customer support tool. Use it if that vendor asked you to apply for zero data retention or Enterprise Frontier Safeguards. If no vendor asked you, see [Apply for Enterprise Frontier Safeguards](https://platform.claude.com/docs/en/manage-claude/enterprise-frontier-safeguards/apply) instead.

Your vendor gives you a link that opens the Verification Portal, Anthropic’s site for applying to programs. The portal calls your vendor a platform or partner. The application is for established organizations that Anthropic can verify from public records. Anthropic reviews each application, which can take several weeks.

If Anthropic approves your company, your requests through the vendor can get the following:

* **Data retention exemption:** [Covered Models](https://platform.claude.com/docs/en/manage-claude/api-and-data-retention#model-specific-data-retention-requirements), the models that require data retention, run under the vendor’s [Legacy zero data retention (Legacy ZDR)](https://platform.claude.com/docs/en/manage-claude/enterprise-frontier-safeguards/faq#glossary).
* **[Enterprise Frontier Safeguards](https://platform.claude.com/docs/en/manage-claude/enterprise-frontier-safeguards/overview) (EFS):** Your requests get EFS if the vendor supports it.

If Anthropic already approved your company, link your organization in [step 3, Link your organization and apply](https://platform.claude.com/docs/en/manage-claude/enterprise-frontier-safeguards/apply-from-a-link#submit), and skip the application. Then, go to [step 5, Finish setup](https://platform.claude.com/docs/en/manage-claude/enterprise-frontier-safeguards/apply-from-a-link#accept-the-terms).

<Warning>
  Enterprise Frontier Safeguards is in beta. It’s available under your agreement with Anthropic, such as the Internal use only terms, the [Commercial Terms of Service](https://www.anthropic.com/legal/commercial-terms), and the [Service Specific Terms](https://www.anthropic.com/legal/service-specific-terms).
</Warning>

## Before you begin

To apply, you need the following:

* The Organization Admin role in your company’s organization on the Claude API (an individual account can’t apply)
* The Organization Admin role in each organization already linked to it in the portal
* A sign-in with a work email address on your company’s domain

## 1. Check the limits

Through the vendor, approval covers only your company’s internal use, and the application asks you to confirm that.

### Limits of the data retention exemption

* It applies only if the vendor has Legacy ZDR and has completed its own steps with Anthropic.
* It doesn’t cover [Cyber Verification Program requests](https://platform.claude.com/docs/en/manage-claude/enterprise-frontier-safeguards/cyber-verification-program#legacy-zdr).

### Limits of EFS

* EFS is for your organization’s internal use only, unless Anthropic approves your company to [offer EFS to your customers](https://platform.claude.com/docs/en/manage-claude/enterprise-frontier-safeguards/platforms).
* An organization with [HIPAA readiness](https://platform.claude.com/docs/en/manage-claude/api-and-data-retention#hipaa-readiness) turned on can’t get EFS.
* You can’t combine EFS with some Anthropic access programs, so tell your Anthropic account team or [Anthropic support](https://support.claude.com/en/articles/9015913-how-to-get-support) which programs your organizations use. You can combine it with the [Cyber Verification Program](https://platform.claude.com/docs/en/manage-claude/enterprise-frontier-safeguards/cyber-verification-program).

On Claude Platform, accepting the terms gives access to EFS only to organizations that [don’t process protected health information (PHI)](https://platform.claude.com/docs/en/manage-claude/enterprise-frontier-safeguards/setup-console#phi). A Business Associate Agreement (BAA) with Anthropic doesn’t change that. With one, EFS is not currently available on Claude Models on Google Cloud (Google managed) or Amazon Bedrock.

If your company has both a Business Associate Agreement (BAA) with Anthropic and Legacy Zero Data Retention (ZDR), [use EFS in a new organization](https://platform.claude.com/docs/en/manage-claude/enterprise-frontier-safeguards/setup-console#baa). Don’t confirm that your current organization is free of PHI, either in the Verification Portal or through your account team.

Through a vendor, you hold your own bucket and key, which the vendor helps you set up. Your team also reviews each Safety Case. Enterprise Data Controls doesn’t cover requests through a vendor.

## 2. Gather your company’s details

Most answers come from other teams, so ask them early.

| Who has it | What to collect |
| ----- | ----- |
| You | Government ID and a selfie, if you haven’t verified your identity in the portal |
| Legal | Legal name and addresses<br />Registration country, number, and date<br />Majority owner, with any record of ownership |
| Finance | At least one publicly available figure (revenue, valuation, funding raised, or number of employees), with its source |
| Cloud admins | IDs of your other Claude organizations, AWS accounts, Google Cloud projects, and Azure subscriptions that use Claude (project numbers for Google Cloud) |
| Product | Whether people outside your company use a product that you built on Claude<br />Whether they can prompt the model<br />A link to the product, with a short description |
| Security | A security contact who is reachable 24/7 |

The security contact has to be on your email domain.

### Public bodies and universities

Universities and public bodies, such as government agencies, give different details:

| Type | Also collect | You can skip |
| ----- | ----- | ----- |
| Public body | Government web page that names you | Finance figure<br />Majority owner<br />Registration details |
| Private university | Accreditation ID | Registration number |
| Public university | Accreditation ID<br />Government web page that names you | Finance figure<br />Majority owner<br />Registration number |

A separate legal entity, or a government-owned or controlled lab, enterprise, or fund, still gives its registration details.

If the portal asks your government agency for a business check, ask your account team or [contact support](https://support.claude.com/en/articles/9015913-how-to-get-support) before you start it.

## 3. Link your organization and apply

The link lasts about an hour, so ask the vendor for a new one when you’re ready. Apply once for your whole company. If it has more than one Claude organization, [choose the organization that applies](https://platform.claude.com/docs/en/manage-claude/enterprise-frontier-safeguards/apply#choose-organization) before you open the link.

When you link a cloud account in the application, the portal can ask whether it’s for [internal use or customer use](https://platform.claude.com/docs/en/manage-claude/enterprise-frontier-safeguards/setup-console#accept-the-terms-steps). Changing that answer later can take a support request.

To link your organization and apply, follow these steps:

1. Open the link and sign in to your company’s organization. If your company has none, create one and select **Company or organization**.
2. Click **Link profile** to link the organization to your [user profile](https://platform.claude.com/docs/en/manage-claude/user-profiles) at the vendor.
3. From the programs that the portal offers, open **Enterprise Frontier Safeguards** and start the application.
4. Follow the prompts. If the form asks how you’re applying, select **From a platform’s link**.

After you submit, the application’s page shows **In review**. If a message says instead that your organization isn’t eligible yet, the portal didn’t send the application, so no decision follows.

## 4. Wait for the decision

The application’s page shows when to expect a decision and anything that you need to answer or try again.

If you plan to use EFS, prepare for the [program requirements](https://platform.claude.com/docs/en/manage-claude/enterprise-frontier-safeguards/setup-console#program-requirements), which can take time to meet.

Anthropic emails you the decision. Your next step depends on what the page shows:

| What you see | What to do |
| ----- | ----- |
| **Approved**, with **Finish setup** | Go to [step 5, Finish setup](https://platform.claude.com/docs/en/manage-claude/enterprise-frontier-safeguards/apply-from-a-link#accept-the-terms). |
| **You’re approved**, with **Set up organizations** | The EFS terms aren’t open to your company. Where Legacy ZDR applies, you can still get the data retention exemption in [step 5, Finish setup](https://platform.claude.com/docs/en/manage-claude/enterprise-frontier-safeguards/apply-from-a-link#accept-the-terms).<br />For EFS, click **Contact support**. |
| **Setup isn’t open for this organization yet** | You’re approved, but this organization can’t accept the terms. Click **Contact support**. |
| **Not eligible yet** | Anthropic didn’t approve the application, or the approval ended. If the page says when you can apply again, wait until then and click **Apply again**.<br />Otherwise, click **Contact support**. |

## 5. Finish setup

Follow the section that fits what you need.

### Get the data retention exemption

You accept no terms for the exemption. Tell the vendor that you’re approved. The exemption applies once the vendor moves your requests, so ask the vendor when that’s done.

### Turn on EFS

<Warning>
  You can’t undo some setup choices yourself, such as linking another of your organizations, selecting **Customer use**, or accepting the terms.
</Warning>

To turn on EFS, follow these steps:

1. Read [what getting access changes](https://platform.claude.com/docs/en/manage-claude/enterprise-frontier-safeguards/setup-console#what-getting-access-changes).
2. In the [Verification Portal](https://portal.anthropic.com), open **Enterprise Frontier Safeguards** under **Programs**. Click the setup button that it shows, such as **Finish setup**. Answer how each organization is used, with the setup guide’s definitions of [internal use and customer use](https://platform.claude.com/docs/en/manage-claude/enterprise-frontier-safeguards/setup-console#accept-the-terms-steps).
3. Confirm the program requirements and accept the terms.
4. Ask the vendor how to set up your bucket and key. The vendor connects them and turns on EFS in its product. Don’t add cloud resources in the Claude Console for these requests.

The same approval covers requests that you send to Anthropic yourself. To set that up, see [Finish setup](https://platform.claude.com/docs/en/manage-claude/enterprise-frontier-safeguards/apply#accept-the-terms) on the main apply page.