---
title: Enterprise Frontier Safeguards FAQ
url: https://platform.claude.com/docs/en/manage-claude/enterprise-frontier-safeguards/faq
description: Short answers to common questions about Enterprise Frontier Safeguards, with links to the details.
---

<Warning>
  Enterprise Frontier Safeguards is in beta. It’s available under your agreement with Anthropic, such as the Internal use only terms, the [Commercial Terms of Service](https://www.anthropic.com/legal/commercial-terms), and the [Service Specific Terms](https://www.anthropic.com/legal/service-specific-terms).
</Warning>

To set up [Enterprise Frontier Safeguards](https://platform.claude.com/docs/en/manage-claude/enterprise-frontier-safeguards/overview) (EFS), follow the [EFS setup guide for your platform](https://platform.claude.com/docs/en/manage-claude/enterprise-frontier-safeguards/setup-console).

## Data and retention

<AccordionGroup>
  <Accordion title="What is Enterprise Frontier Safeguards (EFS)?">
    [Enterprise Frontier Safeguards](https://platform.claude.com/docs/en/manage-claude/enterprise-frontier-safeguards/overview) (EFS) is Zero Data Retention (ZDR) for eligible organizations that use [Claude’s most capable models](https://platform.claude.com/docs/en/manage-claude/api-and-data-retention#model-specific-data-retention-requirements). Anthropic doesn’t retain your prompts and responses. Sealed Safety Data is written to storage that you own. EFS includes both [customer-owned storage](https://platform.claude.com/docs/en/manage-claude/enterprise-frontier-safeguards/external-storage) and [review of Safety Cases](https://platform.claude.com/docs/en/manage-claude/enterprise-frontier-safeguards/flagged-cases) by people at your organization. A workspace that uses [Anthropic-managed storage](https://platform.claude.com/docs/en/manage-claude/enterprise-frontier-safeguards/faq#glossary) isn’t on EFS, because Anthropic stores encrypted copies of that workspace’s prompts and responses.
  </Accordion>

  <Accordion title="How do I get access to EFS?">
    1. If the [Programs](https://platform.claude.com/settings/programs) page in the Claude Console doesn’t show **Enterprise Frontier Safeguards**, [apply for Enterprise Frontier Safeguards](https://platform.claude.com/docs/en/manage-claude/enterprise-frontier-safeguards/apply).
    2. Once Anthropic confirms that your organization is eligible, an Organization Admin accepts the terms from the [Programs](https://platform.claude.com/settings/programs) page in the Claude Console.
    3. To set up EFS, follow the [EFS setup guide for your platform](https://platform.claude.com/docs/en/manage-claude/enterprise-frontier-safeguards/setup-console).

    On [Claude Models on Google Cloud (Google managed)](https://platform.claude.com/docs/en/manage-claude/enterprise-frontier-safeguards/setup-google-cloud-agent-platform), you get access through your Anthropic account team.

    On Amazon Bedrock, you get access through AWS. See [Enterprise Frontier Safeguards on Amazon Bedrock](https://platform.claude.com/docs/en/manage-claude/enterprise-frontier-safeguards/setup-amazon-bedrock).
  </Accordion>

  <Accordion title="What is the difference between Enterprise Data Controls and EFS?">
    The main difference is where your Sealed Safety Data is stored. With EFS, it’s written to storage that you own, so EFS is Zero Data Retention (ZDR). With [Enterprise Data Controls](https://platform.claude.com/docs/en/manage-claude/enterprise-frontier-safeguards/overview#enterprise-data-controls), a workspace stays on Anthropic-managed storage. On Claude Platform, you can still [use a customer-managed key](https://platform.claude.com/docs/en/manage-claude/enterprise-frontier-safeguards/customer-managed-keys) and [turn off Anthropic Human Review](https://platform.claude.com/docs/en/manage-claude/enterprise-frontier-safeguards/human-review-and-access-transparency#turn-off-anthropic-human-review) for additional control over your data.
  </Accordion>

  <Accordion title="Does EFS apply only to models that require data retention?">
    No. On Claude Platform, EFS applies to every request to every model in a workspace where you enable EFS. That includes models that don’t require data retention. One workspace can’t use EFS for some models and not for others. To use EFS for only some traffic, [use separate workspaces](https://platform.claude.com/docs/en/manage-claude/enterprise-frontier-safeguards/overview#workspace-scope) and choose the workspace by API key or workspace ID.
  </Accordion>

  <Accordion title="Do I have to turn on EFS for my whole organization?">
    No. On Claude Platform, you [turn on EFS](https://platform.claude.com/docs/en/manage-claude/enterprise-frontier-safeguards/setup-console#turn-on-efs-for-a-workspace) one workspace at a time. Your other workspaces, including any on **Legacy ZDR**, don’t change.

    With Legacy ZDR on Claude Models on Google Cloud (Anthropic managed) or Claude Platform on AWS, create a new workspace. Select **Enterprise Frontier Safeguards** as you create it.
  </Accordion>

  <Accordion title="Can a workspace on Legacy ZDR use a model that requires data retention?">
    Only if Anthropic has authorized your organization to use that model under Legacy ZDR. See [Model-specific data retention requirements](https://platform.claude.com/docs/en/manage-claude/api-and-data-retention#model-specific-data-retention-requirements).

    Without that authorization, requests to the model fail. Send them from a workspace that uses EFS instead. You can also use a workspace on [Anthropic-managed storage](https://platform.claude.com/docs/en/manage-claude/enterprise-frontier-safeguards/faq#glossary), where Anthropic stores encrypted copies of your prompts and responses.
  </Accordion>

  <Accordion title="What data does EFS cover?">
    EFS covers requests to the Messages API in a workspace configured for EFS regardless of model. It does not cover data that is stored by Claude Platform features for their own use, even within a Messages API request, such as code execution containers, Files API uploads, Batch API results, and Claude Managed Agents sessions. See [API and data retention](https://platform.claude.com/docs/en/manage-claude/api-and-data-retention#feature-eligibility) for each feature.

    EFS applies from the time the configuration takes effect. Data written earlier remains where it was written until it expires.
  </Accordion>

  <Accordion title="Can I send protected health information (PHI) to a workspace that uses EFS?">
    No.

    EFS is not a [HIPAA-eligible service](https://platform.claude.com/docs/en/manage-claude/api-and-data-retention#hipaa-readiness) and is not covered under your Business Associate Agreement (BAA). Do not send protected health information (PHI) to a workspace that uses EFS.

    For where to run workloads with PHI, see [Plan your setup](https://platform.claude.com/docs/en/manage-claude/enterprise-frontier-safeguards/setup-console#plan-your-setup).
  </Accordion>

  <Accordion title="Does EFS support the Batch API?">
    Partly. Some organizations can’t use the [Batch API](https://platform.claude.com/docs/en/build-with-claude/batch-processing) in a workspace that uses EFS. To check yours, see [Turn off Anthropic Human Review](https://platform.claude.com/docs/en/manage-claude/enterprise-frontier-safeguards/human-review-and-access-transparency#turn-off-anthropic-human-review).

    If you can use it, these limits apply:

    * **Batches aren’t eligible for ZDR.** Anthropic stores a batch’s prompts and responses outside your bucket for up to 29 days. See [Batch data retention](https://platform.claude.com/docs/en/build-with-claude/batch-processing#data-retention).
    * **Your team can’t review batch requests.** Batches have no Transcript, the readable copy of a prompt and response.

    In either case, you can send each request on its own through the Messages API instead.
  </Accordion>

  <Accordion title="Can I use the Cyber Verification Program with EFS or Legacy ZDR?">
    With EFS, yes, on [some platforms](https://platform.claude.com/docs/en/manage-claude/enterprise-frontier-safeguards/cyber-verification-program#platforms). With Legacy ZDR, you need a [data retention exemption that covers the program](https://platform.claude.com/docs/en/manage-claude/enterprise-frontier-safeguards/cyber-verification-program#legacy-zdr).
  </Accordion>

  <Accordion title="Does EFS support Anthropic’s Claude Managed Agents service?">
    Partly. You can run sessions in some workspaces that use EFS. To check yours, see [Limits on Claude Managed Agents](https://platform.claude.com/docs/en/manage-claude/enterprise-frontier-safeguards/human-review-and-access-transparency#managed-agents-limits). Sessions aren’t eligible for ZDR: Anthropic stores each session’s data, including its prompts and responses, and EFS doesn’t cover that data.
  </Accordion>

  <Accordion title="Does EFS apply to traffic from before I set it up?">
    No. EFS applies once your setup takes effect. See [How long changes take](https://platform.claude.com/docs/en/manage-claude/enterprise-frontier-safeguards/faq#how-long-changes-take).
  </Accordion>

  <Accordion title="Does Anthropic train on my data?">
    Anthropic does not train Claude models on enterprise data without explicit permission.
  </Accordion>
</AccordionGroup>

## Access and review

<AccordionGroup>
  <Accordion title="Who at Anthropic reviews my data?">
    Automated safety monitoring checks your traffic, and no person sees your content at that step. With EFS, Anthropic Human Review is always off. On Anthropic-managed storage, with Anthropic Human Review on, a small, specialized team at Anthropic can review what automated safety monitoring finds. See [when automated safety monitoring accesses your data](https://platform.claude.com/docs/en/manage-claude/enterprise-frontier-safeguards/human-review-and-access-transparency#who-at-anthropic-can-access-your-data).
  </Accordion>

  <Accordion title="How do I know if Anthropic personnel access my data?">
    Access Transparency records access to your data by Anthropic personnel, for everything [Access Transparency covers](https://platform.claude.com/docs/en/manage-claude/access-transparency#what-access-transparency-covers). On Claude Platform, it has no record for data in customer-owned storage. See [Check Access Transparency](https://platform.claude.com/docs/en/manage-claude/enterprise-frontier-safeguards/human-review-and-access-transparency#check-access-transparency).
  </Accordion>

  <Accordion title="Can I add my own classifiers?">
    No. Anthropic’s automated safety monitoring checks your traffic.
  </Accordion>
</AccordionGroup>

## Storage and keys

<AccordionGroup>
  <Accordion title="Which cloud providers does customer-owned storage support?">
    Your bucket’s provider depends on where you use Claude:

    * **Claude Platform:** Amazon S3 or Google Cloud Storage.
    * **[Claude Platform on AWS](https://platform.claude.com/docs/en/build-with-claude/claude-platform-on-aws):** Amazon S3.
    * **[Claude Models on Google Cloud (Anthropic managed)](https://platform.claude.com/docs/en/build-with-claude/claude-models-on-google-cloud/anthropic-managed):** Google Cloud Storage.

    See [Set up customer-owned storage](https://platform.claude.com/docs/en/manage-claude/enterprise-frontier-safeguards/external-storage) or [Set up customer-owned storage on Google Cloud Storage](https://platform.claude.com/docs/en/manage-claude/enterprise-frontier-safeguards/external-storage#google-cloud-storage).
  </Accordion>

  <Accordion title="Can I change what’s in my bucket?">
    Only to write your team’s [response files](https://platform.claude.com/docs/en/manage-claude/enterprise-frontier-safeguards/safety-case-files#response-file), if your bucket receives [Safety Cases](https://platform.claude.com/docs/en/manage-claude/enterprise-frontier-safeguards/faq#glossary). Don’t write anything else to your bucket, and leave the rest of its contents as they are. For an Amazon S3 bucket, see [Give your team access to the bucket](https://platform.claude.com/docs/en/manage-claude/enterprise-frontier-safeguards/external-storage#let-your-team-read-the-bucket) and [What removes data from your bucket](https://platform.claude.com/docs/en/manage-claude/enterprise-frontier-safeguards/external-storage-manage#what-removes-data).
  </Accordion>

  <Accordion title="Can several Anthropic organizations share an AWS account?">
    Yes. See [Create and connect your bucket](https://platform.claude.com/docs/en/manage-claude/enterprise-frontier-safeguards/external-storage#create-the-bucket-and-roles).

    Each organization needs a bucket of its own, with [its own KMS key](https://platform.claude.com/docs/en/manage-claude/enterprise-frontier-safeguards/customer-managed-keys#if-you-use-your-own-bucket), and using a bucket [ties it to one organization](https://platform.claude.com/docs/en/manage-claude/enterprise-frontier-safeguards/external-storage#before-you-begin).
  </Accordion>

  <Accordion title="Can I connect more than one bucket in the same AWS account?">
    Yes. Each bucket needs its own CloudFormation stack or its own Terraform folder. See [Create and connect your bucket](https://platform.claude.com/docs/en/manage-claude/enterprise-frontier-safeguards/external-storage#create-the-bucket-and-roles).
  </Accordion>

  <Accordion title="Can each workspace use its own bucket?">
    On Claude Platform and Claude Platform on AWS, yes. Select each workspace’s bucket in the Claude Console. For Google Cloud Storage, talk to your Anthropic account team first, because [Anthropic limits the number of buckets and workspaces](https://platform.claude.com/docs/en/manage-claude/enterprise-frontier-safeguards/external-storage#gcs-use-your-bucket-in-a-workspace).
  </Accordion>

  <Accordion title="Can I keep Transcripts and Safety Cases in a different bucket from my Sealed Safety Data?">
    Plan on one bucket for both. If a workspace uses both [**Sealed Safety Data storage** and **Safety Case and Transcript storage**](https://platform.claude.com/docs/en/manage-claude/enterprise-frontier-safeguards/customer-owned-storage#the-two-storage-settings), select the same bucket for each. If you select a different bucket, it might not receive Transcripts and Safety Cases, even if the save succeeds. See [Transcripts and Safety Cases in your bucket](https://platform.claude.com/docs/en/manage-claude/enterprise-frontier-safeguards/external-storage#case-and-transcript-bucket).
  </Accordion>

  <Accordion title="What happens to my data if I stop using customer-owned storage?">
    EFS requires customer-owned storage, so a workspace that stops using it leaves EFS. For what happens to your data and the order of the steps, see [Change or stop using your bucket](https://platform.claude.com/docs/en/manage-claude/enterprise-frontier-safeguards/external-storage-manage#change-or-stop-using-your-bucket).

    After you [stop using a bucket](https://platform.claude.com/docs/en/manage-claude/enterprise-frontier-safeguards/external-storage-manage#change-or-stop-using-your-bucket), [delete its storage destination](https://platform.claude.com/docs/en/manage-claude/enterprise-frontier-safeguards/external-storage-manage#delete-a-storage-destination) if you can. If you can’t, talk to your Anthropic account team before you remove Anthropic’s access to the bucket. This applies even once everything in it is past the retention period.
  </Accordion>

  <Accordion title="What changes when I attach a customer-managed key?">
    [Attaching a key](https://platform.claude.com/docs/en/manage-claude/enterprise-frontier-safeguards/customer-managed-keys#attach-a-customer-managed-key) turns off some features and is permanent. First, check [what’s turned off](https://platform.claude.com/docs/en/manage-claude/cmek-coverage-claude-platform#turned-off-or-changed) and read [Before you attach a key](https://platform.claude.com/docs/en/manage-claude/enterprise-frontier-safeguards/customer-managed-keys#before-you-attach-a-key).
  </Accordion>
</AccordionGroup>

## EFS on Claude Platform on AWS

To set up EFS on Claude Platform on AWS, follow [Set up Enterprise Frontier Safeguards on Claude Platform on AWS](https://platform.claude.com/docs/en/manage-claude/enterprise-frontier-safeguards/setup-claude-platform-on-aws). Customer-managed encryption keys are available there with AWS KMS. Access Transparency turns on for one workspace at a time. See [Check Access Transparency](https://platform.claude.com/docs/en/manage-claude/enterprise-frontier-safeguards/human-review-and-access-transparency#check-access-transparency).

## EFS on Claude Models on Google Cloud (Anthropic managed)

To set up EFS on [Claude Models on Google Cloud (Anthropic managed)](https://platform.claude.com/docs/en/build-with-claude/claude-models-on-google-cloud/anthropic-managed), follow [Set up Enterprise Frontier Safeguards on Claude Models on Google Cloud (Anthropic managed)](https://platform.claude.com/docs/en/manage-claude/enterprise-frontier-safeguards/setup-claude-models-on-google-cloud-anthropic-managed). Your bucket is in Google Cloud Storage, and your customer-managed encryption keys are in Google Cloud KMS. For the keys, see [Set up CMEK with Google Cloud KMS](https://platform.claude.com/docs/en/manage-claude/cmek-google-cloud-kms).

## If your key or bucket stops working

On Claude Platform, if your key is revoked or disabled after [it has taken effect](https://platform.claude.com/docs/en/manage-claude/cmek-how-it-works#when-your-key-takes-effect), requests can keep succeeding for up to an hour. After that, requests to the workspace fail. To recover, see [If your key stops working](https://platform.claude.com/docs/en/manage-claude/enterprise-frontier-safeguards/customer-managed-keys#if-your-key-stops-working).

If Anthropic can’t write to your bucket, see [If your bucket stops working](https://platform.claude.com/docs/en/manage-claude/enterprise-frontier-safeguards/external-storage-manage#if-your-bucket-stops-working). For a Google Cloud Storage bucket, see [If your Cloud Storage bucket stops working](https://platform.claude.com/docs/en/manage-claude/enterprise-frontier-safeguards/external-storage#gcs-if-your-bucket-stops-working).

## How long changes take

Plan your checks and your move to production around these times:

| Change | How long it takes |
| ----- | ----- |
| A new workspace, or one with no bucket, [starts using customer-owned storage](https://platform.claude.com/docs/en/manage-claude/enterprise-frontier-safeguards/external-storage#how-long-changes-take) | Usually within 10 minutes, but it can take longer. Once the first new object arrives in your bucket, wait 10 more minutes. |
| [Access Transparency starts recording](https://platform.claude.com/docs/en/manage-claude/enterprise-frontier-safeguards/human-review-and-access-transparency#check-access-transparency) after it turns on | Within 2 hours |
| An Access Transparency event arrives in your Activity Feed | Within 2 business days of the access it records |
| A [customer-managed key](https://platform.claude.com/docs/en/manage-claude/enterprise-frontier-safeguards/customer-managed-keys#attach-a-customer-managed-key) takes effect on a workspace that already serves traffic | Up to a day |
| A change to [Anthropic Human Review](https://platform.claude.com/docs/en/manage-claude/enterprise-frontier-safeguards/human-review-and-access-transparency#turn-off-anthropic-human-review) applies | Up to 2 hours |

## Glossary

| Term | Meaning |
| ----- | ----- |
| Claude Platform | The Claude API, set up in the Claude Console. |
| Automated safety monitoring | Automated systems that look for patterns of misuse across many requests. With EFS, they analyze data stored in your cloud account, and your team reviews any findings. |
| Sealed Safety Data | Prompts, responses, and model reasoning, encrypted in Anthropic’s format. Your team can’t read it, even in your own bucket. See [What’s stored, and where](https://platform.claude.com/docs/en/manage-claude/enterprise-frontier-safeguards/customer-owned-storage#what-is-stored). |
| Transcript | A readable copy of a prompt and response, for your team to read. |
| Safety Correspondence | Safety Cases, Safety Notices, and your Safety Case Responses. Never prompts and responses. |
| Safety data bucket | The bucket in your own cloud account that a workspace uses for Sealed Safety Data. You select it under **Sealed Safety Data storage** on the workspace’s [Data retention](https://platform.claude.com/data-controls/retention) page. EFS requires one. |
| Case bucket | The bucket where Anthropic sends a workspace’s Transcripts and Safety Cases, in a form that your team can read. You select it under [**Safety Case and Transcript storage**](https://platform.claude.com/docs/en/manage-claude/enterprise-frontier-safeguards/customer-owned-storage#the-two-storage-settings). EFS requires one on Claude Models on Google Cloud (Anthropic managed) and Claude Platform on AWS. One bucket can be both the Safety data bucket and the Case bucket, so plan to use one for both. |
| Legacy ZDR | [ZDR](https://platform.claude.com/docs/en/manage-claude/api-and-data-retention) with real-time safeguards but without automated safety monitoring. Anthropic doesn’t store prompts or responses after the API response is returned, except where needed to comply with law or combat misuse. |
| Anthropic-managed storage | Storage that Anthropic runs, used by workspaces on the **Anthropic managed** card. |
| Anthropic managed | A card in the Claude Console for workspaces that use Anthropic-managed storage. It’s the default for the Claude models that [require 30-day data retention](https://platform.claude.com/docs/en/manage-claude/api-and-data-retention#model-specific-data-retention-requirements). |
| Enterprise Data Controls | A set of features for EFS-eligible workspaces that use Anthropic-managed storage instead of EFS. You can use a customer-managed key (CMEK) and, on Claude Platform, turn off Anthropic Human Review. Anthropic still stores your Sealed Safety Data, so this setup isn’t EFS and isn’t ZDR. See [Enterprise Data Controls](https://platform.claude.com/docs/en/manage-claude/enterprise-frontier-safeguards/overview#enterprise-data-controls). |
| Customer-owned storage | Storing your Sealed Safety Data in a bucket in your own cloud account. See [Set up customer-owned storage](https://platform.claude.com/docs/en/manage-claude/enterprise-frontier-safeguards/external-storage) or [Set up customer-owned storage on Google Cloud Storage](https://platform.claude.com/docs/en/manage-claude/enterprise-frontier-safeguards/external-storage#google-cloud-storage). |
| Customer-managed key | An encryption key in your own key management service that encrypts your data. Also called CMEK. See [Use a customer-managed key](https://platform.claude.com/docs/en/manage-claude/enterprise-frontier-safeguards/customer-managed-keys). |
| Human Review | Also called Anthropic Human Review. On Claude Platform with Anthropic-managed storage, if the Claude Console shows **Who reviews flagged cases?**, **Anthropic** turns it on and **My organization** turns it off. With it on, a small, specialized team at Anthropic can review what automated safety monitoring finds. With EFS, it’s always off. See [where you can turn off Anthropic Human Review](https://platform.claude.com/docs/en/manage-claude/enterprise-frontier-safeguards/human-review-and-access-transparency#turn-off-anthropic-human-review). |
| Access Transparency | A record, through the Compliance API, of access to your data by Anthropic personnel, for everything [Access Transparency covers](https://platform.claude.com/docs/en/manage-claude/access-transparency#what-access-transparency-covers). |
| Safety Case | A record that Anthropic may open when automated safety monitoring finds a potential violation of Anthropic’s Usage Policy in a workspace without Anthropic Human Review. It lists the related Transcripts by identifier. [Review Safety Cases](https://platform.claude.com/docs/en/manage-claude/enterprise-frontier-safeguards/flagged-cases) says which workspaces get one. |
| Storage destination | A bucket that you connect under **Storage destinations** on the [Data retention](https://platform.claude.com/data-controls/retention) page in the Claude Console. You select one for a workspace under **Sealed Safety Data storage** or **Safety Case and Transcript storage**. |
| Anthropic-managed key | The key Anthropic uses to encrypt your data when you don’t attach your own. |

## Reference

For API details, see [Customer-managed keys in the Admin API](https://platform.claude.com/docs/en/api/organization/external_keys), the [Compliance API](https://platform.claude.com/docs/en/manage-claude/compliance-api), and [Access Transparency](https://platform.claude.com/docs/en/manage-claude/access-transparency).