---
title: Enterprise Frontier Safeguards on Amazon Bedrock
url: https://platform.claude.com/docs/en/manage-claude/enterprise-frontier-safeguards/setup-amazon-bedrock
description: Find AWS's setup guide for Enterprise Frontier Safeguards on Amazon Bedrock.
---

To use [Enterprise Frontier Safeguards](https://platform.claude.com/docs/en/manage-claude/enterprise-frontier-safeguards/overview) (EFS) on Amazon Bedrock, you get access and set it up through AWS, not in the Claude Console. EFS on Bedrock is in beta.

To offer EFS to your own customers, follow [Offer Enterprise Frontier Safeguards on Amazon Bedrock](https://platform.claude.com/docs/en/manage-claude/enterprise-frontier-safeguards/platforms-amazon-bedrock) instead of this page.

Do not use EFS for traffic that includes protected health information (PHI), even if you have a Business Associate Agreement (BAA) with your cloud provider. If your company has a BAA with Anthropic, EFS is not currently available for your organization on this platform.

<Warning>
  EFS is only live once you connect your own Amazon S3 bucket, even if Bedrock already shows EFS as `enabled`. Until then, Bedrock stores copies of your prompts and responses in storage that AWS manages, and that setup isn’t EFS.
</Warning>

Before you set up EFS for Claude Opus 5.6, check [how data retention works for that model on Bedrock](https://platform.claude.com/docs/en/build-with-claude/claude-on-amazon-bedrock-legacy#data-retention). If AWS confirms that zero data retention is on for that model, you don’t need a bucket for it. Don’t assume that this applies to other models. Ask AWS before you use them without a bucket.

To set up EFS, follow [AWS’s setup guide](https://docs.aws.amazon.com/bedrock/latest/userguide/anthropic-efs-enterprise-data-controls.html). Use it for storage, keys, and Safety Cases too, because the other pages in this guide describe the Claude Console.

To use the Cyber Verification Program, check [what the program needs on this platform](https://platform.claude.com/docs/en/manage-claude/enterprise-frontier-safeguards/cyber-verification-program#amazon-bedrock).

During the beta, some controls and data retention on Bedrock can differ from what this guide describes. Ask AWS for details.