---
title: Enterprise Frontier Safeguards on Google Cloud's Agent Platform
url: https://platform.claude.com/docs/en/manage-claude/enterprise-frontier-safeguards/setup-google-cloud-agent-platform
description: Get access to Enterprise Frontier Safeguards on Google Cloud's Agent Platform, and find the API that sets a project's keys and buckets.
---

With [Enterprise Frontier Safeguards](https://platform.claude.com/docs/en/manage-claude/enterprise-frontier-safeguards/overview) (EFS), Cloud Storage buckets in your Google Cloud project hold encrypted copies of the prompts and responses that EFS covers. EFS is in beta. For supported models and enrollment steps, see [Google’s EFS documentation](https://docs.cloud.google.com/gemini-enterprise-agent-platform/models/partner-models/claude/enterprise-frontier-safeguards).

To offer EFS to your own customers, follow the [Google Cloud setup steps for platforms](https://platform.claude.com/docs/en/manage-claude/enterprise-frontier-safeguards/platforms-claude-on-google-cloud) instead.

Access Transparency doesn’t cover your requests to Claude Models on Google Cloud (Google managed).

Do not use EFS for traffic that includes protected health information (PHI), even if you have a Business Associate Agreement (BAA) with your cloud provider. If your company has a BAA with Anthropic, EFS is not currently available for your organization on this platform.

To set up EFS, contact your Anthropic account team for access and for the setup guide. If you don’t have an account team, contact the [Anthropic sales team](https://claude.com/contact-sales). Tell them first if data retention or data sharing is on for any Claude model in your projects. EFS covers only the endpoints and models that the setup guide lists, and it doesn’t cover batch prediction.

Ask your account team about storage, keys, Transcripts, and Safety Cases too, because the other EFS pages describe the Claude Console.

To use the Cyber Verification Program, check [what the program needs on this platform](https://platform.claude.com/docs/en/manage-claude/enterprise-frontier-safeguards/cyber-verification-program#agent-platform).

## Set a project’s keys and buckets

Use the [data controls API](https://platform.claude.com/docs/en/api/beta/organization/providers/google/projects/data_controls), which is in beta, to set your project’s Cloud Storage buckets and optional Cloud KMS keys. You call it on the Claude API, not on Agent Platform. You need:

* A Claude Console organization that isn’t managed through a cloud provider
* Proof that you own each project that sends requests or holds a key or bucket
* Anthropic’s approval to set keys and buckets

The setup guide from your account team has the full steps, including how to meet these requirements. After you set a bucket, EFS doesn’t use it until you opt your project in, as the guide describes.

### Keep an old key or bucket working

<Warning>
  After you replace, remove, or turn off a key or bucket setting, keep that key or bucket working in Google Cloud, with the access that you granted. Anthropic still needs it for the data already stored.
</Warning>

To see how long to keep it, [retrieve the project’s data controls](https://platform.claude.com/docs/en/api/beta/organization/providers/google/projects/data_controls/retrieve). The key or bucket moves to `retired_keys` (java, php: `retiredKeys`; csharp, go: `RetiredKeys`) or `retired_buckets` (java, php: `retiredBuckets`; csharp, go: `RetiredBuckets`) only after EFS stops using it for new data. Keep it until the `expires_at` (java, php: `expiresAt`; csharp, go: `ExpiresAt`) time listed there.