---
title: Set up Enterprise Frontier Safeguards on Claude Models on Google Cloud (Anthropic managed)
url: https://platform.claude.com/docs/en/manage-claude/enterprise-frontier-safeguards/setup-claude-models-on-google-cloud-anthropic-managed
description: Turn on Enterprise Frontier Safeguards for a workspace on Claude Models on Google Cloud (Anthropic managed), and choose its storage and key.
---

<Warning>
  Enterprise Frontier Safeguards is in beta. It’s available under your agreement with Anthropic, such as the Internal use only terms, the [Commercial Terms of Service](https://www.anthropic.com/legal/commercial-terms), and the [Service Specific Terms](https://www.anthropic.com/legal/service-specific-terms).
</Warning>

To set up [Enterprise Frontier Safeguards](https://platform.claude.com/docs/en/manage-claude/enterprise-frontier-safeguards/overview) (EFS), open the Claude Console from the Google Cloud console. EFS applies to every request to every model in a workspace where you turn it on. To decide which workspaces should use it, see [Plan your setup](https://platform.claude.com/docs/en/manage-claude/enterprise-frontier-safeguards/setup-claude-models-on-google-cloud-anthropic-managed#plan-your-setup).

Setup has three parts:

1. Add cloud resources: your storage bucket and encryption key.
2. Turn on EFS for a workspace.
3. Check your setup.

## Plan your setup

Plan your setup first, because you can’t undo some of the choices.

First, decide which [workspaces](https://platform.claude.com/docs/en/manage-claude/workspaces) use Enterprise Frontier Safeguards. To use EFS for only some traffic, use separate workspaces. The Default Workspace can’t use EFS.

If your organization has a Legacy Zero Data Retention (ZDR) arrangement, use a new workspace for EFS, and select the **Enterprise Frontier Safeguards** card as you create it. In the Claude Console, you can’t select that card for an existing workspace on **Legacy ZDR**.

<Warning>
  EFS is not a [HIPAA-eligible service](https://platform.claude.com/docs/en/manage-claude/api-and-data-retention#hipaa-readiness) and is not covered under your Business Associate Agreement (BAA). Do not send protected health information (PHI) to a workspace that uses EFS.
</Warning>

For workloads with PHI, use a separate organization with HIPAA readiness turned on.

HIPAA readiness needs a BAA with Anthropic, which [rules out EFS on two other platforms](https://platform.claude.com/docs/en/manage-claude/enterprise-frontier-safeguards/setup-console#baa).

Finally, answer these questions:

<AccordionGroup>
  <Accordion title="Where should my bucket be, and what does it cost?">
    Choose the cloud account and region for your bucket before you start:

    * **Google Cloud Storage:** See [what the bucket and its project need](https://platform.claude.com/docs/en/manage-claude/enterprise-frontier-safeguards/external-storage#gcs-before-you-begin) and the [supported regions](https://platform.claude.com/docs/en/manage-claude/enterprise-frontier-safeguards/external-storage#supported-regions).

    Anthropic doesn’t charge for EFS, but your cloud provider bills you for storage, reads, writes, and key operations, plus any applicable network transfer. Anthropic reads and writes your bucket from its own regions, which can affect your network transfer costs.
  </Accordion>

  <Accordion title="Who on my team needs to be involved?">
    To set up EFS and review Safety Cases afterward, you need these people:

    | Who | What they do |
    | ----- | ----- |
    | A cloud admin | Runs a setup file from the Claude Console that creates the bucket and a key and gives Anthropic access, for [Google Cloud Storage](https://platform.claude.com/docs/en/manage-claude/enterprise-frontier-safeguards/external-storage#gcs-create-the-bucket). |
    | An Organization Admin | In the Claude Console, connects the bucket, turns on EFS for each workspace, and attaches any key. |
    | Your reviewers | [Review Safety Cases](https://platform.claude.com/docs/en/manage-claude/enterprise-frontier-safeguards/flagged-cases). |
  </Accordion>
</AccordionGroup>

## Before you begin

To set up Enterprise Frontier Safeguards, you need the following:

* [`roles/claude.admin`](https://platform.claude.com/docs/en/build-with-claude/claude-models-on-google-cloud/anthropic-managed#using-the-claude-console) on the Google Cloud project whose organization will use EFS.
* [Access to EFS](https://platform.claude.com/docs/en/manage-claude/enterprise-frontier-safeguards/setup-claude-models-on-google-cloud-anthropic-managed#what-getting-access-changes) for your organization. Getting access can change settings that you can’t change back.
* To use your own key: [customer-managed keys turned on](https://platform.claude.com/docs/en/manage-claude/cmek#availability) for your organization.

To open the Claude Console, go to [Claude Platform](https://console.cloud.google.com/agent-platform/claude-platform) in the Google Cloud console and select your project. Then, select **Anthropic managed** and click **Open Claude Console**. Do this before you follow links on this page to the Claude Console. Each link opens in the Anthropic organization that your browser is signed in to. To check which organization you’re in, go to **Settings** > **Organization**. **Google Cloud project number** must show your project’s number, not its ID. If the page has no such row, you’re probably in another organization.

## What getting access changes

A BAA on its own doesn’t keep you from using EFS on this platform.

<Warning>
  Accepting the terms turns on the Compliance API for your organization, and for any other eligible organization linked to your [Verification Portal](https://portal.anthropic.com) profile.
</Warning>

Accepting the terms also enables an Organization Admin to turn off Anthropic Human Review. If your Anthropic account team has already given your organization access, skip this section.

Only eligible organizations can get Enterprise Frontier Safeguards. If Anthropic hasn’t approved yours, [apply for Enterprise Frontier Safeguards](https://platform.claude.com/docs/en/manage-claude/enterprise-frontier-safeguards/apply) first. These limits apply:

* EFS is for your organization’s internal use only, unless Anthropic approves your company to [offer EFS to your customers](https://platform.claude.com/docs/en/manage-claude/enterprise-frontier-safeguards/platforms).
* An organization with [HIPAA readiness](https://platform.claude.com/docs/en/manage-claude/api-and-data-retention#hipaa-readiness) turned on can’t get EFS.
* You can’t combine EFS with some Anthropic access programs, so tell your Anthropic account team or [Anthropic support](https://support.claude.com/en/articles/9015913-how-to-get-support) which programs your organizations use. You can combine it with the [Cyber Verification Program](https://platform.claude.com/docs/en/manage-claude/enterprise-frontier-safeguards/cyber-verification-program).

Accepting the terms changes more than the workspaces you plan to use. Read these main changes before you accept:

<AccordionGroup>
  <Accordion title="You can’t turn off Access Transparency once it’s on">
    [Access Transparency](https://platform.claude.com/docs/en/manage-claude/enterprise-frontier-safeguards/human-review-and-access-transparency#check-access-transparency) records Anthropic personnel access to the [data that Access Transparency covers](https://platform.claude.com/docs/en/manage-claude/access-transparency#what-access-transparency-covers). When it turns on depends on where you use Claude:

    * **Claude Platform or Claude Models on Google Cloud (Anthropic managed):** It turns on for one workspace at a time, when you turn on EFS, attach a customer-managed key, or turn off Anthropic Human Review for that workspace.
    * **Claude Platform on AWS:** It turns on for one workspace at a time, when you turn on EFS for the workspace or attach a customer-managed key to it.
    * **Any of these, if you offer EFS to your customers:** [Different Access Transparency rules](https://platform.claude.com/docs/en/manage-claude/enterprise-frontier-safeguards/platforms-workspace-rules#when-it-turns-on) apply only in the organization that carries your customers’ traffic.

    To find out which of your organizations and workspaces have Access Transparency, ask your Anthropic account team.
  </Accordion>

  <Accordion title="The Compliance API turns on and starts recording activity">
    You can’t turn the Compliance API off yourself in a Claude Console organization that has Enterprise Frontier Safeguards. An organization that’s linked to your [Verification Portal](https://portal.anthropic.com) profile after you accept can get the Compliance API too.

    If a Claude Console organization has a [parent organization](https://platform.claude.com/docs/en/manage-claude/compliance-api-access#which-key-do-you-need), the Compliance API doesn’t spread to that parent or to the other organizations under it. To learn which key reads the organization’s activity, see [Linked Claude Console organizations with Enterprise Frontier Safeguards](https://platform.claude.com/docs/en/manage-claude/compliance-api-access#linked-organizations-with-efs).
  </Accordion>

  <Accordion title="Anthropic can copy data to your storage">
    Getting access also means that workspaces that are configured to retain data, either in Anthropic-managed storage or in your own bucket, may keep copies of your API requests and responses. Your team can read a copy only if you connect **Safety Case and Transcript storage** or if Anthropic [flags it for your review](https://platform.claude.com/docs/en/manage-claude/enterprise-frontier-safeguards/flagged-cases). Reconfiguring workspace or organization settings later doesn’t remove copies already kept.
  </Accordion>
</AccordionGroup>

### Accept the terms

You get access to EFS only after you accept the terms and Anthropic has a record that your organization doesn’t process PHI. That record [rules out HIPAA readiness](https://platform.claude.com/docs/en/manage-claude/enterprise-frontier-safeguards/setup-console#phi) for your organization.

If your company has both a Business Associate Agreement (BAA) with Anthropic and Legacy Zero Data Retention (ZDR), [use EFS in a new organization](https://platform.claude.com/docs/en/manage-claude/enterprise-frontier-safeguards/setup-console#baa). Don’t confirm that your current organization is free of PHI, either in the Verification Portal or through your account team.

Before you accept the terms, the Verification Portal can ask you to confirm the [program requirements](https://platform.claude.com/docs/en/manage-claude/enterprise-frontier-safeguards/setup-console#program-requirements).

To accept the terms, go to the [Programs](https://platform.claude.com/settings/programs) page in the Claude Console and click **Accept terms** on the **Enterprise Frontier Safeguards** card. If you don’t see **Accept terms** there, click **Open Verification Portal** on the same page, and then click **Accept terms** in the Verification Portal.

If the portal asks about PHI, follow its prompts. If it doesn’t, ask your Anthropic account team to add the record.

Some cases need another step:

* If the portal’s **Enterprise Frontier Safeguards** card shows **Apply**, go to [Apply for Enterprise Frontier Safeguards](https://platform.claude.com/docs/en/manage-claude/enterprise-frontier-safeguards/apply).
* If the card shows **View**, your company already applied. If the application’s page shows **Finish setup**, click it to reach the terms. Otherwise, see [Wait for the decision](https://platform.claude.com/docs/en/manage-claude/enterprise-frontier-safeguards/apply#wait-for-the-decision).
* If you can’t open the portal or none of these cases explains why you have no access, ask your Anthropic account team or [contact support](https://support.claude.com/en/articles/9015913-how-to-get-support).

## 1. Add cloud resources

To use Enterprise Frontier Safeguards, you need your own bucket. Your own encryption key is optional. Without one, a workspace uses an Anthropic-managed key. To add your bucket and key, go to the [Data retention](https://platform.claude.com/data-controls/retention) page in the Claude Console and select **Organization** at the top of the page.

To use your own key, create a [customer-managed key](https://platform.claude.com/docs/en/manage-claude/cmek-google-cloud-kms) in Google Cloud KMS, then register it with Anthropic under **Encryption keys**. Follow the **Claude Platform** tab and stop before **Attach the key to a workspace**. Use a different key from your bucket’s own key, which you create with the bucket.

To set up your bucket for customer-owned storage, use a new bucket for this organization alone. If this organization already has a bucket, you can use that one. Follow [Set up customer-owned storage on Google Cloud Storage](https://platform.claude.com/docs/en/manage-claude/enterprise-frontier-safeguards/external-storage?cloud=gcp#google-cloud-storage) to the end of [Create and test the bucket](https://platform.claude.com/docs/en/manage-claude/enterprise-frontier-safeguards/external-storage?cloud=gcp#gcs-create-the-bucket).

Cloud Audit Logs doesn’t record some changes that you make on the Data retention page. These are changes to storage destinations, the policy for new workspaces, and a workspace’s storage, key, or Anthropic Human Review.

## 2. Turn on EFS for a workspace

To turn on Enterprise Frontier Safeguards, create a workspace. Then, select the **Enterprise Frontier Safeguards** card and your storage, add your own key if you use one, and save once.

Some organizations that already have access to EFS have one more step. It applies if your organization has both a [Legacy Zero Data Retention (ZDR)](https://platform.claude.com/docs/en/manage-claude/enterprise-frontier-safeguards/faq#glossary) arrangement and a Business Associate Agreement (BAA) with Anthropic. Each time you turn on EFS for a workspace, the Claude Console shows a required checkbox about protected health information.

<Steps>
  <Step title="Create a workspace">
    Create a new workspace for EFS on the [Workspaces](https://platform.claude.com/settings/workspaces) page, even if you already have workspaces. The Default Workspace can’t use EFS.

    * **If you can select an Enterprise Frontier Safeguards card:** You can turn on EFS as you create the workspace. First, read the rest of this part. Then, select the card, your bucket under both storage settings, and your key if you use one. Create the workspace and go to [Check your setup](https://platform.claude.com/docs/en/manage-claude/enterprise-frontier-safeguards/setup-claude-models-on-google-cloud-anthropic-managed#check-your-setup).
    * **Otherwise, if your organization has a Legacy Zero Data Retention (ZDR) arrangement:** Don’t create the workspace. Check that your bucket passed **Test setup**. If it did, contact your Anthropic account team.
    * **Otherwise:** Create the workspace and continue with the next step.

    Don’t send requests to the workspace until you reach [Check your setup](https://platform.claude.com/docs/en/manage-claude/enterprise-frontier-safeguards/setup-claude-models-on-google-cloud-anthropic-managed#check-your-setup).
  </Step>

  <Step title="Select Enterprise Frontier Safeguards">
    Go to the [Data retention](https://platform.claude.com/data-controls/retention) page in the Claude Console. At the top of the page, switch from **Organization** to the workspace that you created for EFS. Then, select the **Enterprise Frontier Safeguards** card. Stay on this page for the remaining steps, and don’t save until the last one.

    If you can’t select the card, check that your bucket passed **Test setup**. If it did, contact your Anthropic account team.
  </Step>

  <Step title="Select your storage">
    Select your bucket under **Sealed Safety Data storage**. Then, select the same bucket under **Safety Case and Transcript storage**. If you don’t select a bucket under **Safety Case and Transcript storage**, your save fails.

    <Warning>
      Once a workspace uses your bucket, the bucket is tied to this organization, and you can’t delete its storage destination. Treat the tie as permanent.
    </Warning>

    Before you save, read [Use your Cloud Storage bucket in a workspace](https://platform.claude.com/docs/en/manage-claude/enterprise-frontier-safeguards/external-storage?cloud=gcp#gcs-use-your-bucket-in-a-workspace).

    To move to another bucket, ask your Anthropic account team first.

    If the Claude Console doesn’t show **Safety Case and Transcript storage**, contact your Anthropic account team before you save. If it refuses your bucket, contact them before you connect another bucket. After you save a bucket under **Safety Case and Transcript storage**, you can’t clear that setting while the workspace is on EFS.

    <Warning>
      Check that the [Compliance API](https://platform.claude.com/docs/en/manage-claude/compliance-api) is on before you send requests, and keep it on. Requests that you send while it’s off might not have a Transcript, even after you turn it on. In another tab, find the **Compliance API** toggle on the [Compliance](https://platform.claude.com/data-controls/compliance) page.
    </Warning>
  </Step>

  <Step title="Attach a customer-managed key">
    To encrypt your data with your own key, select the key under **Encryption key**. Attaching a key is permanent, so read the [limitations of customer-managed keys](https://platform.claude.com/docs/en/manage-claude/cmek#what-you-commit-to) before you save or create the workspace.
  </Step>

  <Step title="Save">
    When you save or create the workspace with your bucket, the Claude Console turns [Anthropic Human Review](https://platform.claude.com/docs/en/manage-claude/enterprise-frontier-safeguards/human-review-and-access-transparency#turn-off-anthropic-human-review) off for the workspace. With EFS, Anthropic Human Review is always off. Once the change takes effect, [a small, specialized team at Anthropic](https://platform.claude.com/docs/en/manage-claude/enterprise-frontier-safeguards/human-review-and-access-transparency#who-at-anthropic-can-access-your-data) no longer reviews the workspace’s new prompts and responses. From then on, reviewing [Safety Cases](https://platform.claude.com/docs/en/manage-claude/enterprise-frontier-safeguards/flagged-cases) is your team’s job. [Monitor your bucket](https://platform.claude.com/docs/en/manage-claude/enterprise-frontier-safeguards/flagged-cases#set-up-alerts), because the 7 days to respond start when Anthropic sends a Safety Case.
  </Step>
</Steps>

## 3. Check your setup

<Warning>
  Until [your bucket selection takes effect](https://platform.claude.com/docs/en/manage-claude/enterprise-frontier-safeguards/external-storage?cloud=gcp#confirm-that-objects-arrive), Sealed Safety Data might go to Anthropic-managed storage, even if your organization has a Legacy Zero Data Retention (ZDR) arrangement. Until then, send only test requests with no sensitive data to this workspace.
</Warning>

Send test requests to the workspace. Use the [new workspace’s ID](https://platform.claude.com/docs/en/build-with-claude/claude-models-on-google-cloud/anthropic-managed#find-your-workspace-id) in these requests, and in every later request that EFS should cover. Then, [confirm that objects arrive](https://platform.claude.com/docs/en/manage-claude/enterprise-frontier-safeguards/external-storage?cloud=gcp#confirm-that-objects-arrive) in your bucket. These objects are Sealed Safety Data and don’t show that Transcripts or Safety Cases arrive.

Send nothing but test requests until 10 minutes after the first new object arrives under `safeguards-data/slab/` in your organization’s folder of the bucket. Keep your traffic on your existing workspaces until then. If another workspace already sends data to this bucket, new objects don’t show that this change took effect. In that case, ask your Anthropic account team before you send real traffic.

On the [Workspaces](https://platform.claude.com/settings/workspaces) page, select the workspace and check that **Cases, transcripts** under **Data retention** shows your bucket. If it’s missing or shows anything else, contact your Anthropic account team before you send real traffic.

## Next steps

<CardGroup cols={2}>
  <Card title="If your key stops working" icon="lock" href="https://platform.claude.com/docs/en/manage-claude/enterprise-frontier-safeguards/customer-managed-keys#if-your-key-stops-working">
    What happens to requests, and what to do.
  </Card>

  <Card title="If your bucket stops working" icon="database" href="https://platform.claude.com/docs/en/manage-claude/enterprise-frontier-safeguards/external-storage?cloud=gcp#gcs-if-your-bucket-stops-working">
    What happens to your data, and how to restore your bucket.
  </Card>

  <Card title="Stop using your bucket" icon="sliders" href="https://platform.claude.com/docs/en/manage-claude/enterprise-frontier-safeguards/external-storage?cloud=gcp#gcs-stop-using-your-bucket">
    Keep your data when you stop using your bucket.
  </Card>
</CardGroup>