---
title: Set up Enterprise Frontier Safeguards on Claude Platform
url: https://platform.claude.com/docs/en/manage-claude/enterprise-frontier-safeguards/setup-console
description: Turn on Enterprise Frontier Safeguards for a Claude Platform workspace and choose its storage and key.
---

<Warning>
  Enterprise Frontier Safeguards is in beta. It’s available under your agreement with Anthropic, such as the Internal use only terms, the [Commercial Terms of Service](https://www.anthropic.com/legal/commercial-terms), and the [Service Specific Terms](https://www.anthropic.com/legal/service-specific-terms).
</Warning>

You set up [Enterprise Frontier Safeguards](https://platform.claude.com/docs/en/manage-claude/enterprise-frontier-safeguards/overview) (EFS) in the Claude Console. EFS applies to every request to every model in a [workspace](https://platform.claude.com/docs/en/manage-claude/workspaces) where you turn it on. To decide which workspaces should use it, see [Plan your setup](https://platform.claude.com/docs/en/manage-claude/enterprise-frontier-safeguards/setup-console#plan-your-setup).

Setup has five parts:

1. Get access.
2. Add cloud resources: your storage buckets and encryption keys.
3. Turn on EFS for a workspace.
4. Optionally, set a policy for new workspaces.
5. Check your setup.

## Plan your setup

Plan your setup first, because you can’t undo some of the choices.

First, decide which [workspaces](https://platform.claude.com/docs/en/manage-claude/workspaces) use Enterprise Frontier Safeguards. On Claude Platform, EFS covers [every request to every model in a workspace](https://platform.claude.com/docs/en/manage-claude/enterprise-frontier-safeguards/overview#workspace-scope). To use EFS for only some traffic, use separate workspaces. The Default Workspace can’t use EFS.

### Keep PHI out of EFS

On Claude Platform, accepting the terms gives access to EFS only to organizations that don’t process protected health information (PHI). A Business Associate Agreement (BAA) with Anthropic doesn’t change that.

<Warning>
  EFS is not a [HIPAA-eligible service](https://platform.claude.com/docs/en/manage-claude/api-and-data-retention#hipaa-readiness) and is not covered under your Business Associate Agreement (BAA). Do not send protected health information (PHI) to a workspace that uses EFS.
</Warning>

In the [Verification Portal](https://portal.anthropic.com), you confirm which organizations don’t process PHI. Creating or linking an organization there usually includes that confirmation. Anthropic keeps a record of it, which has three effects:

* **PHI stays out of the whole organization.** A separate workspace isn’t enough, so run those workloads in an organization that doesn’t get EFS.
* **The organization can’t turn on [HIPAA readiness](https://platform.claude.com/docs/en/manage-claude/api-and-data-retention#hipaa-readiness).**
* **Only [Anthropic support](https://support.claude.com/en/articles/9015913-how-to-get-support) can remove the record.** Removing it can end the organization’s access to EFS and make its API requests fail.

### If your company has or needs a BAA

With a BAA, where you run EFS and workloads with PHI depends on [Legacy Zero Data Retention (ZDR)](https://platform.claude.com/docs/en/manage-claude/enterprise-frontier-safeguards/faq#glossary). To check what your BAA covers, see the [HIPAA Implementation Guide](https://trust.anthropic.com/resources).

| Your company has | Run EFS in | Run workloads with PHI in |
| ----- | ----- | ----- |
| Legacy ZDR that your BAA coverage relies on | A new organization | Your Legacy ZDR workspace, in an organization without the [no-PHI record](https://platform.claude.com/docs/en/manage-claude/enterprise-frontier-safeguards/setup-console#phi) |
| Legacy ZDR that your BAA coverage doesn’t rely on | A new organization | A separate organization with HIPAA readiness turned on |
| No Legacy ZDR | An organization with no PHI in any workspace | A separate organization with HIPAA readiness turned on |

With Legacy ZDR, contact your Anthropic account team about the new organization before you accept the terms.

<Warning>
  With a BAA and Legacy ZDR, your current organization might already hold PHI, so keep the no-PHI record off it. Don’t answer **No** to its PHI question, don’t link it from another organization, and don’t request the record.
</Warning>

HIPAA readiness needs a BAA with Anthropic. With one, EFS is not currently available on Claude Models on Google Cloud (Google managed) or Amazon Bedrock. If you already use EFS there, ask your Anthropic account team before you turn on HIPAA readiness.

### Check your other choices

Then, check which steps you can undo and what else each step changes. Only a [customer-managed key](https://platform.claude.com/docs/en/manage-claude/enterprise-frontier-safeguards/customer-managed-keys) is optional.

| Step | Can you undo it? | What else it changes |
| ----- | ----- | ----- |
| Get access for an organization | Not by yourself. To remove your organization’s access, contact your Anthropic account team. | Turns on the [Compliance API](https://platform.claude.com/docs/en/manage-claude/compliance-api) for your organization. Getting access doesn’t turn EFS on for any workspace. |
| [Attach a customer-managed key](https://platform.claude.com/docs/en/manage-claude/enterprise-frontier-safeguards/customer-managed-keys#attach-a-customer-managed-key) | No. It’s permanent. | Can permanently turn on [Access Transparency](https://platform.claude.com/docs/en/manage-claude/enterprise-frontier-safeguards/human-review-and-access-transparency#check-access-transparency). Also turns off some features. See [what changes with a key](https://platform.claude.com/docs/en/manage-claude/cmek-coverage-claude-platform#turned-off-or-changed). |
| Use [customer-owned storage](https://platform.claude.com/docs/en/manage-claude/enterprise-frontier-safeguards/external-storage) | Partly. You can [change or stop using your bucket](https://platform.claude.com/docs/en/manage-claude/enterprise-frontier-safeguards/external-storage-manage#change-or-stop-using-your-bucket), but stopping takes the workspace off EFS. | Can permanently turn on Access Transparency. Needs Anthropic [Human Review](https://platform.claude.com/docs/en/manage-claude/enterprise-frontier-safeguards/human-review-and-access-transparency#turn-off-anthropic-human-review) off, so people at your organization must review [Safety Cases](https://platform.claude.com/docs/en/manage-claude/enterprise-frontier-safeguards/flagged-cases#where-cases-arrive). Plan to use the bucket with [one Anthropic organization only](https://platform.claude.com/docs/en/manage-claude/enterprise-frontier-safeguards/external-storage#before-you-begin). |

Finally, answer these questions:

<AccordionGroup>
  <Accordion title="Where should my bucket be, and what does it cost?">
    Choose the cloud account and region for your bucket before you start:

    * **Amazon S3:** See [Create and connect your bucket](https://platform.claude.com/docs/en/manage-claude/enterprise-frontier-safeguards/external-storage#create-the-bucket-and-roles) and the [supported AWS regions](https://platform.claude.com/docs/en/manage-claude/enterprise-frontier-safeguards/external-storage#create-the-bucket). Anthropic recommends `us-east-1`.
    * **Google Cloud Storage:** See [what the bucket and its project need](https://platform.claude.com/docs/en/manage-claude/enterprise-frontier-safeguards/external-storage#gcs-before-you-begin) and the [supported regions](https://platform.claude.com/docs/en/manage-claude/enterprise-frontier-safeguards/external-storage#supported-regions).

    If your AWS organization blocks outside accounts with resource control policies (RCPs), ask early for [an exception for Anthropic’s AWS account](https://platform.claude.com/docs/en/manage-claude/enterprise-frontier-safeguards/external-storage#if-an-aws-organization-policy-blocks-anthropic).

    Anthropic doesn’t charge for EFS, but your cloud provider bills you for storage, reads, writes, and key operations, plus any applicable network transfer. Anthropic reads and writes your bucket from its own regions, which can affect your network transfer costs.
  </Accordion>

  <Accordion title="Who on my team needs to be involved?">
    To set up EFS and review Safety Cases afterward, you need these people:

    | Who | What they do |
    | ----- | ----- |
    | A cloud admin | Runs a setup file from the Claude Console that creates the bucket and a key and gives Anthropic access, for [Amazon S3](https://platform.claude.com/docs/en/manage-claude/enterprise-frontier-safeguards/external-storage#create-the-bucket-and-roles) or [Google Cloud Storage](https://platform.claude.com/docs/en/manage-claude/enterprise-frontier-safeguards/external-storage#gcs-create-the-bucket). |
    | An Organization Admin | In the Claude Console, connects the bucket, turns on EFS for each workspace, and attaches any key. |
    | Your reviewers | [Review Safety Cases](https://platform.claude.com/docs/en/manage-claude/enterprise-frontier-safeguards/flagged-cases). |
  </Accordion>
</AccordionGroup>

## Before you begin

To set up Enterprise Frontier Safeguards, you need the following:

* The Organization Admin role in the Claude Console.

## 1. Get access

To get access on Claude Platform, an Organization Admin accepts the terms for your organization. Accepting the terms also enables an Organization Admin to turn off Anthropic Human Review. If your Anthropic account team has already given your organization access, skip this section.

<Warning>
  Accepting the terms turns on the Compliance API for your organization, and for any other eligible organization linked to your [Verification Portal](https://portal.anthropic.com) profile.
</Warning>

### What getting access changes

Only eligible organizations can get Enterprise Frontier Safeguards. If Anthropic hasn’t approved yours, [apply for Enterprise Frontier Safeguards](https://platform.claude.com/docs/en/manage-claude/enterprise-frontier-safeguards/apply) first. These limits apply:

* EFS is for your organization’s internal use only, unless Anthropic approves your company to [offer EFS to your customers](https://platform.claude.com/docs/en/manage-claude/enterprise-frontier-safeguards/platforms).
* An organization with [HIPAA readiness](https://platform.claude.com/docs/en/manage-claude/api-and-data-retention#hipaa-readiness) turned on can’t get EFS.
* You can’t combine EFS with some Anthropic access programs, so tell your Anthropic account team or [Anthropic support](https://support.claude.com/en/articles/9015913-how-to-get-support) which programs your organizations use. You can combine it with the [Cyber Verification Program](https://platform.claude.com/docs/en/manage-claude/enterprise-frontier-safeguards/cyber-verification-program).

Accepting the terms changes more than the workspaces you plan to use. Read these main changes before you accept:

<AccordionGroup>
  <Accordion title="You can’t turn off Access Transparency once it’s on">
    [Access Transparency](https://platform.claude.com/docs/en/manage-claude/enterprise-frontier-safeguards/human-review-and-access-transparency#check-access-transparency) records Anthropic personnel access to the [data that Access Transparency covers](https://platform.claude.com/docs/en/manage-claude/access-transparency#what-access-transparency-covers). When it turns on depends on where you use Claude:

    * **Claude Platform or Claude Models on Google Cloud (Anthropic managed):** It turns on for one workspace at a time, when you turn on EFS, attach a customer-managed key, or turn off Anthropic Human Review for that workspace.
    * **Claude Platform on AWS:** It turns on for one workspace at a time, when you turn on EFS for the workspace or attach a customer-managed key to it.
    * **Any of these, if you offer EFS to your customers:** [Different Access Transparency rules](https://platform.claude.com/docs/en/manage-claude/enterprise-frontier-safeguards/platforms-workspace-rules#when-it-turns-on) apply only in the organization that carries your customers’ traffic.

    To find out which of your organizations and workspaces have Access Transparency, ask your Anthropic account team.
  </Accordion>

  <Accordion title="The Compliance API turns on and starts recording activity">
    You can’t turn the Compliance API off yourself in a Claude Console organization that has Enterprise Frontier Safeguards. An organization that’s linked to your [Verification Portal](https://portal.anthropic.com) profile after you accept can get the Compliance API too.

    If a Claude Console organization has a [parent organization](https://platform.claude.com/docs/en/manage-claude/compliance-api-access#which-key-do-you-need), the Compliance API doesn’t spread to that parent or to the other organizations under it. To learn which key reads the organization’s activity, see [Linked Claude Console organizations with Enterprise Frontier Safeguards](https://platform.claude.com/docs/en/manage-claude/compliance-api-access#linked-organizations-with-efs).
  </Accordion>

  <Accordion title="Anthropic can copy data to your storage">
    Getting access also means that workspaces that are configured to retain data, either in Anthropic-managed storage or in your own bucket, may keep copies of your API requests and responses. Your team can read a copy only if you connect **Safety Case and Transcript storage** or if Anthropic [flags it for your review](https://platform.claude.com/docs/en/manage-claude/enterprise-frontier-safeguards/flagged-cases). Reconfiguring workspace or organization settings later doesn’t remove copies already kept.
  </Accordion>
</AccordionGroup>

### Prepare for the program requirements

Before you accept the terms, the Verification Portal can ask you to confirm that your company will meet these requirements:

* Respond to Anthropic’s alerts within 48 hours and report back within 7 days.
* Use phishing-resistant multi-factor authentication.
* For [**Internal use**](https://platform.claude.com/docs/en/manage-claude/enterprise-frontier-safeguards/setup-console#accept-the-terms-steps), separate traffic with workspaces within 2 weeks.
* For **Customer use**, separate traffic with [user profiles](https://platform.claude.com/docs/en/manage-claude/user-profiles) before you serve customers.

To check what a requirement covers, ask your Anthropic account team or [contact support](https://support.claude.com/en/articles/9015913-how-to-get-support) before you accept.

### Accept the terms

The Verification Portal can ask how your company uses your organization and other organizations linked to it, and whether each one [processes PHI](https://platform.claude.com/docs/en/manage-claude/enterprise-frontier-safeguards/setup-console#phi). It asks before you accept the terms. Your answer about use can take effect immediately:

* **Internal use:** Only your team uses Claude, such as for coding help.
* **Customer use:** People outside your business use your product or service, even if it’s free or your end users cannot prompt the model. Switching to **Customer use** ends access that’s only for internal use and can block some requests.

<Warning>
  You can’t switch from **Customer use** back to **Internal use** yourself, and you can’t remove a record that an organization doesn’t process PHI. [Contact support](https://support.claude.com/en/articles/9015913-how-to-get-support).
</Warning>

If one organization has both uses, choose **Customer use**. The portal can create or link a separate **Internal use** organization for you. Either way, it links the two organizations, and that link can’t be undone. Then, move internal traffic to the **Internal use** organization.

To accept the terms, go to the [Programs](https://platform.claude.com/settings/programs) page in the Claude Console and click **Accept terms** on the **Enterprise Frontier Safeguards** card. If you don’t see **Accept terms** there, sign in to the [Verification Portal](https://portal.anthropic.com), select your organization, and click **Accept terms**.

If your organization has access, the [Programs](https://platform.claude.com/settings/programs) page shows **Enterprise Frontier Safeguards** with a **Configure** button.

Some cases need another step:

* If the portal’s **Enterprise Frontier Safeguards** card shows **Apply**, go to [Apply for Enterprise Frontier Safeguards](https://platform.claude.com/docs/en/manage-claude/enterprise-frontier-safeguards/apply).
* If the card shows **View**, your company already applied, so see [Wait for the decision](https://platform.claude.com/docs/en/manage-claude/enterprise-frontier-safeguards/apply#wait-for-the-decision) on that page.
* If a linked organization doesn’t process PHI but has no access to EFS, click **Change** at the end of the portal’s **Enterprise Frontier Safeguards** page and answer the PHI question. If you don’t see **Change** or the question, ask your account team. If you have a BAA and Legacy ZDR, read [If your company has or needs a BAA](https://platform.claude.com/docs/en/manage-claude/enterprise-frontier-safeguards/setup-console#baa) first.
* Support handles some switches from **Internal use** to **Customer use**. Examples include organizations whose company accepted the terms and organizations with [Cyber Verification Program](https://support.claude.com/en/articles/14604842) access or any form of [zero data retention](https://platform.claude.com/docs/en/manage-claude/api-and-data-retention).
* If you can’t sign in to the portal or none of these cases explains why you have no access, ask your Anthropic account team or [contact support](https://support.claude.com/en/articles/9015913-how-to-get-support).

## 2. Add cloud resources

To use Enterprise Frontier Safeguards, you need your own bucket. Your own encryption key is optional. Without one, a workspace uses an Anthropic-managed key. To add your bucket and key, go to the [Data retention](https://platform.claude.com/data-controls/retention) page in the Claude Console and select **Organization** at the top of the page.

To use your own key, create a [customer-managed key](https://platform.claude.com/docs/en/manage-claude/enterprise-frontier-safeguards/customer-managed-keys) in your own key management service, then register it with Anthropic under **Encryption keys**.

To set up your bucket for [customer-owned storage](https://platform.claude.com/docs/en/manage-claude/enterprise-frontier-safeguards/external-storage), follow the steps for your cloud provider:

* **Amazon S3:** Follow [Set up customer-owned storage on Amazon S3](https://platform.claude.com/docs/en/manage-claude/enterprise-frontier-safeguards/external-storage#amazon-s3) to the end of [Create and connect your bucket](https://platform.claude.com/docs/en/manage-claude/enterprise-frontier-safeguards/external-storage#create-the-bucket-and-roles).
* **Google Cloud Storage:** Follow [Set up customer-owned storage on Google Cloud Storage](https://platform.claude.com/docs/en/manage-claude/enterprise-frontier-safeguards/external-storage#google-cloud-storage) to the end of [Create and test the bucket](https://platform.claude.com/docs/en/manage-claude/enterprise-frontier-safeguards/external-storage#gcs-create-the-bucket).

Workspaces can use your bucket once **Test setup** passes.

## 3. Turn on EFS for a workspace

To turn on Enterprise Frontier Safeguards for a workspace, go to the [Data retention](https://platform.claude.com/data-controls/retention) page in the Claude Console. Select **Enterprise Frontier Safeguards** for the workspace first, then your storage, then your own key if you want one, and save.

With EFS, Anthropic Human Review is always off, so your organization is responsible for reviewing any [Safety Cases](https://platform.claude.com/docs/en/manage-claude/enterprise-frontier-safeguards/flagged-cases) that Anthropic sends you. When you save, the Claude Console turns [Anthropic Human Review](https://platform.claude.com/docs/en/manage-claude/enterprise-frontier-safeguards/human-review-and-access-transparency#turn-off-anthropic-human-review) off for the workspace.

Decide who on your team reviews Safety Cases. To learn how Safety Cases reach your team, see [Get Safety Cases](https://platform.claude.com/docs/en/manage-claude/enterprise-frontier-safeguards/flagged-cases#prepare).

Some organizations that already have access to EFS have one more step. It applies if your organization has both a [Legacy Zero Data Retention (ZDR)](https://platform.claude.com/docs/en/manage-claude/enterprise-frontier-safeguards/faq#glossary) arrangement and a Business Associate Agreement (BAA) with Anthropic. Each time you turn on EFS for a workspace, the Claude Console shows a required checkbox about protected health information.

<Steps>
  <Step title="Select Enterprise Frontier Safeguards">
    To select the **Enterprise Frontier Safeguards** card as you create a workspace, first read the rest of this part. Then, create the workspace on the [Workspaces](https://platform.claude.com/settings/workspaces) page and select **Enterprise Frontier Safeguards**, your storage, and your key if you use one. Then, go to [Check your setup](https://platform.claude.com/docs/en/manage-claude/enterprise-frontier-safeguards/setup-console#check-your-setup).

    If you can’t select your bucket as you create the workspace, check that it passed **Test setup**. If that doesn’t help, or the Claude Console doesn’t finish creating the workspace, contact your Anthropic account team.

    To select the card for a workspace that you already have, switch from **Organization** to the workspace at the top of the [Data retention](https://platform.claude.com/data-controls/retention) page. You can’t select **Enterprise Frontier Safeguards** for the Default Workspace.

    If the workspace handles PHI, don’t move it to EFS. See [Keep PHI out of EFS](https://platform.claude.com/docs/en/manage-claude/enterprise-frontier-safeguards/setup-console#phi).

    Otherwise, select the **Enterprise Frontier Safeguards** card. If the Claude Console marks the card **Ineligible**, the badge’s tooltip says why and what to do.
  </Step>

  <Step title="Select your storage">
    <Warning>
      Until [your bucket selection takes effect](https://platform.claude.com/docs/en/manage-claude/enterprise-frontier-safeguards/external-storage#how-long-changes-take), Sealed Safety Data might go to Anthropic-managed storage, even from a new workspace, and even if your organization has a Legacy Zero Data Retention (ZDR) arrangement. Send only test requests with no sensitive data to this workspace until 10 minutes after the first new object arrives under `slab/` or `safeguards-data/slab/` in your bucket.
    </Warning>

    One exception is an existing workspace on **Legacy ZDR** that gets its first bucket in this step. Until your bucket selection takes effect, Anthropic retains no more of that workspace’s data than on Legacy ZDR.

    Select your bucket under **Sealed Safety Data storage**. The Claude Console can’t create a workspace with **Enterprise Frontier Safeguards** without one. Optionally, select it under **Safety Case and Transcript storage** too, now or later. A workspace has two storage settings:

    * **Sealed Safety Data storage:** Sets where Anthropic sends [Sealed Safety Data](https://platform.claude.com/docs/en/manage-claude/enterprise-frontier-safeguards/customer-owned-storage#what-is-stored): prompts, responses, and model reasoning, encrypted in Anthropic’s format. Your team can’t read Sealed Safety Data, even in your own bucket.
    * **Safety Case and Transcript storage:** Sets where Anthropic sends Transcripts and Safety Cases for your team to read. To receive them in your bucket, see [Transcripts and Safety Cases in your bucket](https://platform.claude.com/docs/en/manage-claude/enterprise-frontier-safeguards/external-storage#case-and-transcript-bucket).

    If you leave **Safety Case and Transcript storage** at **Not copied to your storage**, your team gets Safety Cases only if your organization has [access to the Safety Cases API](https://platform.claude.com/docs/en/manage-claude/enterprise-frontier-safeguards/safety-cases-api#get-access).

    Once a workspace uses your bucket, the bucket is tied to this organization. Treat the tie as permanent. For a Google Cloud Storage bucket, also read [Use your Cloud Storage bucket in a workspace](https://platform.claude.com/docs/en/manage-claude/enterprise-frontier-safeguards/external-storage#gcs-use-your-bucket-in-a-workspace) before you save.

    <Warning>
      Check that the Compliance API is on before you send requests, and keep it on. Requests that you send while it’s off have no Transcript, so your team can’t review them later. To find the setting, see [Set up the Compliance API](https://platform.claude.com/docs/en/manage-claude/compliance-api-access#set-up-the-compliance-api).
    </Warning>
  </Step>

  <Step title="Attach a customer-managed key">
    To encrypt your data with your own key, select the key under **Encryption key**. You can select a key once you’ve [created and registered it](https://platform.claude.com/docs/en/manage-claude/enterprise-frontier-safeguards/customer-managed-keys#attach-a-customer-managed-key). Attaching a key is permanent, so read the [limitations of customer-managed keys](https://platform.claude.com/docs/en/manage-claude/cmek#what-you-commit-to) before you save.

    On a workspace that already serves traffic, the key can take up to a day to take effect after you save.

    A key also turns off some features. See [what changes with a key](https://platform.claude.com/docs/en/manage-claude/cmek-coverage-claude-platform#turned-off-or-changed).
  </Step>
</Steps>

## 4. Set a policy for new workspaces

Optionally, you can set an organization-wide policy so that new workspaces use EFS controls. With a policy, you select the settings for new workspaces. You can require that [Anthropic Human Review](https://platform.claude.com/docs/en/manage-claude/enterprise-frontier-safeguards/human-review-and-access-transparency#turn-off-anthropic-human-review) is on or off (under **Who reviews flagged cases?**), require customer-owned storage or a customer-managed key, or name a specific bucket or key.

[Register a key](https://platform.claude.com/docs/en/manage-claude/enterprise-frontier-safeguards/setup-console#add-cloud-resources) or [add a bucket](https://platform.claude.com/docs/en/manage-claude/enterprise-frontier-safeguards/external-storage) before you require them, or no one can create a workspace that keeps Sealed Safety Data.

To set or change the policy, select **Organization** at the top of the [Data retention](https://platform.claude.com/data-controls/retention) page in the Claude Console and find **Policy for new workspaces**.

The policy applies to new workspaces and doesn’t change workspaces that already exist. To change an existing workspace, see [Turn on EFS for a workspace](https://platform.claude.com/docs/en/manage-claude/enterprise-frontier-safeguards/setup-console#turn-on-efs-for-a-workspace). If a request to create or change a workspace breaks the policy, Anthropic refuses it.

## 5. Check your setup

Send test requests with no sensitive data to the workspace. New objects appear under `slab/` or `safeguards-data/slab/` in the bucket that you selected under **Sealed Safety Data storage**, once [your bucket selection takes effect](https://platform.claude.com/docs/en/manage-claude/enterprise-frontier-safeguards/external-storage#how-long-changes-take). Wait 10 minutes after the first new object before you send real traffic. If another workspace already sends data to this bucket, new objects don’t show that this change took effect, so ask your Anthropic account team before you send real traffic.

## Check who reaches your bucket and key

To see who reaches your Amazon S3 bucket and your customer-managed key, check your own logs. If you find another caller, contact your Anthropic account team.

* **Amazon S3 bucket:** Open **Event history** in AWS CloudTrail in `us-east-2`, even if your bucket is in another region. Every `AssumeRole` call into the IAM roles that your setup created should come from the Anthropic AWS account that your setup file named. The Claude Console’s setup files name account `804820989669`. To log reads, writes, and deletes of objects too, see [Anthropic’s calls in AWS CloudTrail](https://platform.claude.com/docs/en/manage-claude/enterprise-frontier-safeguards/external-storage-manage#cloudtrail).
* **Customer-managed key:** Once [your key takes effect](https://platform.claude.com/docs/en/manage-claude/cmek-how-it-works#when-your-key-takes-effect), your key’s audit log shows calls from Anthropic, but not one for each request. Every call outside your team should come from the identity that [the setup page for your key’s service](https://platform.claude.com/docs/en/manage-claude/cmek#set-it-up) names. In AWS CloudTrail, that identity shows `userIdentity.accountId` `915198916910` and a `userIdentity.principalId` that ends in `:anthropic-cmek`.

## Next steps

<CardGroup cols={2}>
  <Card title="Review Safety Cases" icon="file" href="https://platform.claude.com/docs/en/manage-claude/enterprise-frontier-safeguards/flagged-cases">
    Receive, investigate, and respond to the Safety Cases that Anthropic sends.
  </Card>

  <Card title="If your key stops working" icon="lock" href="https://platform.claude.com/docs/en/manage-claude/enterprise-frontier-safeguards/customer-managed-keys#if-your-key-stops-working">
    What happens to requests, and what to do.
  </Card>

  <Card title="If your bucket stops working" icon="database" href="https://platform.claude.com/docs/en/manage-claude/enterprise-frontier-safeguards/external-storage-manage#if-your-bucket-stops-working">
    What happens to your data, and how to recover.
  </Card>

  <Card title="Change or stop using your bucket" icon="sliders" href="https://platform.claude.com/docs/en/manage-claude/enterprise-frontier-safeguards/external-storage-manage#change-or-stop-using-your-bucket">
    Move to a new bucket or take a workspace off EFS.
  </Card>
</CardGroup>