---
title: Set up Enterprise Frontier Safeguards on Claude Platform on AWS
url: https://platform.claude.com/docs/en/manage-claude/enterprise-frontier-safeguards/setup-claude-platform-on-aws
description: Turn on Enterprise Frontier Safeguards for a Claude Platform on AWS workspace and choose its storage and key.
---

<Warning>
  Enterprise Frontier Safeguards is in beta. It’s available under your agreement with Anthropic, such as the Internal use only terms, the [Commercial Terms of Service](https://www.anthropic.com/legal/commercial-terms), and the [Service Specific Terms](https://www.anthropic.com/legal/service-specific-terms).
</Warning>

You set up [Enterprise Frontier Safeguards](https://platform.claude.com/docs/en/manage-claude/enterprise-frontier-safeguards/overview) (EFS) in the Claude Console, which you open from the AWS Console. EFS applies to every request to every model in a workspace where you turn it on. To decide which workspaces should use it, see [Plan your setup](https://platform.claude.com/docs/en/manage-claude/enterprise-frontier-safeguards/setup-claude-platform-on-aws#plan-your-setup).

Setup has three parts:

1. Add cloud resources: your storage buckets and encryption keys.
2. Turn on EFS for a workspace.
3. Check your setup.

## Plan your setup

Plan your setup first, because you can’t undo some of the choices.

First, decide which [workspaces](https://platform.claude.com/docs/en/manage-claude/workspaces) use Enterprise Frontier Safeguards. To use EFS for only some traffic, use separate workspaces. The Default Workspace can’t use EFS.

If your organization has a Legacy Zero Data Retention (ZDR) arrangement, use a new workspace for EFS, and select the **Enterprise Frontier Safeguards** card as you create it. In the Claude Console, you can’t select that card for an existing workspace on **Legacy ZDR**.

<Warning>
  EFS is not a [HIPAA-eligible service](https://platform.claude.com/docs/en/manage-claude/api-and-data-retention#hipaa-readiness) and is not covered under your Business Associate Agreement (BAA). Do not send protected health information (PHI) to a workspace that uses EFS.
</Warning>

For workloads with PHI, use a separate organization with HIPAA readiness turned on.

HIPAA readiness needs a BAA with Anthropic, which [rules out EFS on two other platforms](https://platform.claude.com/docs/en/manage-claude/enterprise-frontier-safeguards/setup-console#baa).

Then, check which steps you can undo and what else each step changes. Only a [customer-managed key](https://platform.claude.com/docs/en/manage-claude/enterprise-frontier-safeguards/customer-managed-keys) is optional.

| Step | Can you undo it? | What else it changes |
| ----- | ----- | ----- |
| Get access for an organization | Not by yourself. To remove your organization’s access, contact your Anthropic account team. | Turns on the [Compliance API](https://platform.claude.com/docs/en/manage-claude/compliance-api) for your organization. Getting access doesn’t turn EFS on for any workspace. |
| [Attach a customer-managed key](https://platform.claude.com/docs/en/manage-claude/enterprise-frontier-safeguards/customer-managed-keys#attach-a-customer-managed-key) | No. It’s permanent. | Can permanently turn on [Access Transparency](https://platform.claude.com/docs/en/manage-claude/enterprise-frontier-safeguards/human-review-and-access-transparency#check-access-transparency). Also turns off some features. See [what changes with a key](https://platform.claude.com/docs/en/manage-claude/cmek-coverage-claude-platform#turned-off-or-changed). |
| Use [customer-owned storage](https://platform.claude.com/docs/en/manage-claude/enterprise-frontier-safeguards/external-storage) | Partly. You can [change or stop using your bucket](https://platform.claude.com/docs/en/manage-claude/enterprise-frontier-safeguards/external-storage-manage#change-or-stop-using-your-bucket), but stopping takes the workspace off EFS. | Can permanently turn on Access Transparency. Needs Anthropic [Human Review](https://platform.claude.com/docs/en/manage-claude/enterprise-frontier-safeguards/human-review-and-access-transparency#turn-off-anthropic-human-review) off, so people at your organization must review [Safety Cases](https://platform.claude.com/docs/en/manage-claude/enterprise-frontier-safeguards/flagged-cases#where-cases-arrive). Plan to use the bucket with [one Anthropic organization only](https://platform.claude.com/docs/en/manage-claude/enterprise-frontier-safeguards/external-storage#before-you-begin). |

Finally, answer these questions:

<AccordionGroup>
  <Accordion title="Where should my bucket be, and what does it cost?">
    Choose the cloud account and region for your bucket before you start:

    * **Amazon S3:** See [Create and connect your bucket](https://platform.claude.com/docs/en/manage-claude/enterprise-frontier-safeguards/external-storage#create-the-bucket-and-roles) and the [supported AWS regions](https://platform.claude.com/docs/en/manage-claude/enterprise-frontier-safeguards/external-storage#create-the-bucket). Anthropic recommends `us-east-1`.

    If your AWS organization blocks outside accounts with resource control policies (RCPs), ask early for [an exception for Anthropic’s AWS account](https://platform.claude.com/docs/en/manage-claude/enterprise-frontier-safeguards/external-storage#if-an-aws-organization-policy-blocks-anthropic).

    Anthropic doesn’t charge for EFS, but your cloud provider bills you for storage, reads, writes, and key operations, plus any applicable network transfer. Anthropic reads and writes your bucket from its own regions, which can affect your network transfer costs.
  </Accordion>

  <Accordion title="Who on my team needs to be involved?">
    To set up EFS and review Safety Cases afterward, you need these people:

    | Who | What they do |
    | ----- | ----- |
    | A cloud admin | Runs a setup file from the Claude Console that creates the bucket and a key and gives Anthropic access, for [Amazon S3](https://platform.claude.com/docs/en/manage-claude/enterprise-frontier-safeguards/external-storage#create-the-bucket-and-roles). |
    | An Organization Admin | In the Claude Console, connects the bucket, turns on EFS for each workspace, and attaches any key. |
    | Your reviewers | [Review Safety Cases](https://platform.claude.com/docs/en/manage-claude/enterprise-frontier-safeguards/flagged-cases). |
  </Accordion>
</AccordionGroup>

## Before you begin

To set up Enterprise Frontier Safeguards, you need the following:

* The Admin role in the Claude Console. To get the role, go to the **Claude Platform on AWS** service page in the AWS Console, select **Admin**, and click **Sign in**. Sign in this way before you follow links on this page to the Claude Console. Each link opens in the Anthropic organization that your browser is signed in to.
* [Access to EFS](https://platform.claude.com/docs/en/manage-claude/enterprise-frontier-safeguards/setup-claude-platform-on-aws#what-getting-access-changes) for your organization.
* [IAM permissions](https://platform.claude.com/docs/en/manage-claude/enterprise-frontier-safeguards/setup-claude-platform-on-aws#iam-permissions) for your IAM principal.

Use a new workspace for EFS, even if you already have workspaces. Anthropic recommends that you set its **AWS region** to `us-east-2` to avoid network transfer costs, but it isn’t required. You can’t change the region later.

If your organization has a Legacy Zero Data Retention (ZDR) arrangement, follow these steps:

1. [Add your bucket](https://platform.claude.com/docs/en/manage-claude/enterprise-frontier-safeguards/setup-claude-platform-on-aws#add-cloud-resources), check that it passes **Test setup**, and then come back to this list.
2. Read [Turn on EFS for a workspace](https://platform.claude.com/docs/en/manage-claude/enterprise-frontier-safeguards/setup-claude-platform-on-aws#turn-on-efs-for-a-workspace).
3. Create the workspace on the [Workspaces](https://platform.claude.com/settings/workspaces) page. As you create it, select the **Enterprise Frontier Safeguards** card and your bucket under both storage settings. If you can’t select the card or your bucket, or the Claude Console doesn’t finish creating the workspace, contact your Anthropic account team.
4. To use your own key, [create and register it](https://platform.claude.com/docs/en/manage-claude/enterprise-frontier-safeguards/setup-claude-platform-on-aws#add-cloud-resources), and attach it on the workspace’s [Data retention](https://platform.claude.com/data-controls/retention) page.
5. Go to [Check your setup](https://platform.claude.com/docs/en/manage-claude/enterprise-frontier-safeguards/setup-claude-platform-on-aws#check-your-setup).

Otherwise, before you start, create the workspace on the [Workspaces](https://platform.claude.com/settings/workspaces) page, and don’t select the **Enterprise Frontier Safeguards** card. That card needs your bucket, which you add after you create the workspace. Don’t send requests to the workspace until you [turn on EFS for it](https://platform.claude.com/docs/en/manage-claude/enterprise-frontier-safeguards/setup-claude-platform-on-aws#turn-on-efs-for-a-workspace).

## What getting access changes

A BAA on its own doesn’t keep you from using EFS on this platform.

<Warning>
  Accepting the terms turns on the Compliance API for your organization, and for any other eligible organization linked to your [Verification Portal](https://portal.anthropic.com) profile.
</Warning>

Accepting the terms also enables an Organization Admin to turn off Anthropic Human Review. If your Anthropic account team has already given your organization access, skip this section.

Only eligible organizations can get Enterprise Frontier Safeguards. If Anthropic hasn’t approved yours, [apply for Enterprise Frontier Safeguards](https://platform.claude.com/docs/en/manage-claude/enterprise-frontier-safeguards/apply) first. These limits apply:

* EFS is for your organization’s internal use only, unless Anthropic approves your company to [offer EFS to your customers](https://platform.claude.com/docs/en/manage-claude/enterprise-frontier-safeguards/platforms).
* An organization with [HIPAA readiness](https://platform.claude.com/docs/en/manage-claude/api-and-data-retention#hipaa-readiness) turned on can’t get EFS.
* You can’t combine EFS with some Anthropic access programs, so tell your Anthropic account team or [Anthropic support](https://support.claude.com/en/articles/9015913-how-to-get-support) which programs your organizations use. You can combine it with the [Cyber Verification Program](https://platform.claude.com/docs/en/manage-claude/enterprise-frontier-safeguards/cyber-verification-program).

Accepting the terms changes more than the workspaces you plan to use. Read these main changes before you accept:

<AccordionGroup>
  <Accordion title="You can’t turn off Access Transparency once it’s on">
    [Access Transparency](https://platform.claude.com/docs/en/manage-claude/enterprise-frontier-safeguards/human-review-and-access-transparency#check-access-transparency) records Anthropic personnel access to the [data that Access Transparency covers](https://platform.claude.com/docs/en/manage-claude/access-transparency#what-access-transparency-covers). When it turns on depends on where you use Claude:

    * **Claude Platform or Claude Models on Google Cloud (Anthropic managed):** It turns on for one workspace at a time, when you turn on EFS, attach a customer-managed key, or turn off Anthropic Human Review for that workspace.
    * **Claude Platform on AWS:** It turns on for one workspace at a time, when you turn on EFS for the workspace or attach a customer-managed key to it.
    * **Any of these, if you offer EFS to your customers:** [Different Access Transparency rules](https://platform.claude.com/docs/en/manage-claude/enterprise-frontier-safeguards/platforms-workspace-rules#when-it-turns-on) apply only in the organization that carries your customers’ traffic.

    To find out which of your organizations and workspaces have Access Transparency, ask your Anthropic account team.
  </Accordion>

  <Accordion title="The Compliance API turns on and starts recording activity">
    You can’t turn the Compliance API off yourself in a Claude Console organization that has Enterprise Frontier Safeguards. An organization that’s linked to your [Verification Portal](https://portal.anthropic.com) profile after you accept can get the Compliance API too.

    If a Claude Console organization has a [parent organization](https://platform.claude.com/docs/en/manage-claude/compliance-api-access#which-key-do-you-need), the Compliance API doesn’t spread to that parent or to the other organizations under it. To learn which key reads the organization’s activity, see [Linked Claude Console organizations with Enterprise Frontier Safeguards](https://platform.claude.com/docs/en/manage-claude/compliance-api-access#linked-organizations-with-efs).
  </Accordion>

  <Accordion title="Anthropic can copy data to your storage">
    Getting access also means that workspaces that are configured to retain data, either in Anthropic-managed storage or in your own bucket, may keep copies of your API requests and responses. Your team can read a copy only if you connect **Safety Case and Transcript storage** or if Anthropic [flags it for your review](https://platform.claude.com/docs/en/manage-claude/enterprise-frontier-safeguards/flagged-cases). Reconfiguring workspace or organization settings later doesn’t remove copies already kept.
  </Accordion>
</AccordionGroup>

### Accept the terms

You get access to EFS only after you accept the terms and Anthropic has a record that your organization doesn’t process PHI. That record [rules out HIPAA readiness](https://platform.claude.com/docs/en/manage-claude/enterprise-frontier-safeguards/setup-console#phi) for your organization.

If your company has both a Business Associate Agreement (BAA) with Anthropic and Legacy Zero Data Retention (ZDR), [use EFS in a new organization](https://platform.claude.com/docs/en/manage-claude/enterprise-frontier-safeguards/setup-console#baa). Don’t confirm that your current organization is free of PHI, either in the Verification Portal or through your account team.

Before you accept the terms, the Verification Portal can ask you to confirm the [program requirements](https://platform.claude.com/docs/en/manage-claude/enterprise-frontier-safeguards/setup-console#program-requirements).

To accept the terms, go to the [Programs](https://platform.claude.com/settings/programs) page in the Claude Console and click **Accept terms** on the **Enterprise Frontier Safeguards** card. If you don’t see **Accept terms** there, click **Open Verification Portal** on the same page, and then click **Accept terms** in the Verification Portal.

If the portal asks about PHI, follow its prompts. If it doesn’t, ask your Anthropic account team to add the record.

Some cases need another step:

* If the portal’s **Enterprise Frontier Safeguards** card shows **Apply**, go to [Apply for Enterprise Frontier Safeguards](https://platform.claude.com/docs/en/manage-claude/enterprise-frontier-safeguards/apply).
* If the card shows **View**, your company already applied. If the application’s page shows **Finish setup**, click it to reach the terms. Otherwise, see [Wait for the decision](https://platform.claude.com/docs/en/manage-claude/enterprise-frontier-safeguards/apply#wait-for-the-decision).
* If you can’t open the portal or none of these cases explains why you have no access, ask your Anthropic account team or [contact support](https://support.claude.com/en/articles/9015913-how-to-get-support).

## 1. Add cloud resources

To use Enterprise Frontier Safeguards, you need your own bucket. Your own encryption key is optional. Without one, a workspace uses an Anthropic-managed key. To add your bucket and key, go to the [Data retention](https://platform.claude.com/data-controls/retention) page in the Claude Console and select **Organization** at the top of the page.

To use your own key, create a [customer-managed key](https://platform.claude.com/docs/en/manage-claude/cmek-claude-platform-on-aws) in AWS KMS, in the workspace’s region, then register it with Anthropic under **Encryption keys**. The linked guide’s sample key policy needs the workspace’s compartment ID, so create the workspace first.

To set up your bucket for [customer-owned storage](https://platform.claude.com/docs/en/manage-claude/enterprise-frontier-safeguards/external-storage?cloud=aws), read [what the bucket and its AWS account need](https://platform.claude.com/docs/en/manage-claude/enterprise-frontier-safeguards/external-storage?cloud=aws#before-you-begin), then [create and connect your bucket](https://platform.claude.com/docs/en/manage-claude/enterprise-frontier-safeguards/external-storage?cloud=aws#create-the-bucket-and-roles). In the Claude Console, the **Connect storage** dialog fills in **AWS account ID** with the ID of the AWS account where you signed up. To create your bucket in a different AWS account, change the ID. Workspaces can use your bucket once **Test setup** passes.

## 2. Turn on EFS for a workspace

To turn on Enterprise Frontier Safeguards for a workspace, go to the [Data retention](https://platform.claude.com/data-controls/retention) page in the Claude Console. For the workspace, select **Enterprise Frontier Safeguards** and your storage, add your own key if you want one, and save once.

<Steps>
  <Step title="Select Enterprise Frontier Safeguards">
    If your organization has a Legacy Zero Data Retention (ZDR) arrangement, you will need to create a new workspace to use EFS. The Claude Console marks the **Enterprise Frontier Safeguards** card **Ineligible** for an existing workspace on **Legacy ZDR**. To use EFS, select the card as you create the workspace, as [Before you begin](https://platform.claude.com/docs/en/manage-claude/enterprise-frontier-safeguards/setup-claude-platform-on-aws#before-you-begin) describes. Keep your traffic on your existing workspaces until you finish [Check your setup](https://platform.claude.com/docs/en/manage-claude/enterprise-frontier-safeguards/setup-claude-platform-on-aws#check-your-setup).

    Otherwise, at the top of the page, switch from **Organization** to the workspace that you created for EFS. Then, select the **Enterprise Frontier Safeguards** card.

    If the Claude Console marks the card **Ineligible**, the badge’s tooltip says why and what to do. If the Claude Console hides the card, contact your Anthropic account team.

    Stay on this page for the remaining steps, and don’t save until the last one.
  </Step>

  <Step title="Select your storage">
    <Warning>
      Until [your bucket selection takes effect](https://platform.claude.com/docs/en/manage-claude/enterprise-frontier-safeguards/external-storage?cloud=aws#how-long-changes-take), Sealed Safety Data might go to Anthropic-managed storage, even from a new workspace, and even if your organization has a Legacy ZDR arrangement. Send only test requests with no sensitive data to this workspace until 10 minutes after the first new object arrives under `slab/` or `safeguards-data/slab/` in your bucket.
    </Warning>

    Select your bucket under both of the workspace’s storage settings:

    * **Sealed Safety Data storage:** Sets where Anthropic sends [Sealed Safety Data](https://platform.claude.com/docs/en/manage-claude/enterprise-frontier-safeguards/customer-owned-storage?cloud=aws#what-is-stored): prompts, responses, and model reasoning, encrypted in Anthropic’s format. Your team can’t read Sealed Safety Data, even in your own bucket.
    * **Safety Case and Transcript storage:** Sets where Anthropic sends Transcripts and [Safety Cases](https://platform.claude.com/docs/en/manage-claude/enterprise-frontier-safeguards/flagged-cases) for your team to read.

    Select your bucket under **Safety Case and Transcript storage** even if the Claude Console marks that setting as optional. EFS requires a bucket there. If you leave that setting empty, your save might fail or leave Anthropic Human Review on.

    Keep these points in mind when you select your bucket:

    * If the Claude Console doesn’t show **Safety Case and Transcript storage**, contact your Anthropic account team before you save. If the Claude Console refuses your bucket, contact your Anthropic account team before you connect another bucket.
    * After you save a bucket under **Safety Case and Transcript storage**, you can’t clear that setting while the workspace is on EFS. To [move to another bucket](https://platform.claude.com/docs/en/manage-claude/enterprise-frontier-safeguards/external-storage-manage#change-your-bucket), ask your Anthropic account team first.
    * If your bucket stops working, tell your Anthropic account team as soon as you notice. Anthropic can’t write data to your bucket during the failure. About 1 day after that data was sent, Anthropic deletes whatever it hasn’t recovered. See [If your bucket stops working](https://platform.claude.com/docs/en/manage-claude/enterprise-frontier-safeguards/external-storage-manage#if-your-bucket-stops-working).

    Once a workspace uses your bucket, the bucket is tied to this organization, and you can’t delete its storage destination. Treat the tie as permanent.

    <Warning>
      Check that the [Compliance API](https://platform.claude.com/docs/en/manage-claude/compliance-api) is on before you send requests, and keep it on. Requests that you send while it’s off might not have a Transcript, even after you turn it on. In another tab, find the **Compliance API** toggle on the [Compliance](https://platform.claude.com/data-controls/compliance) page.
    </Warning>
  </Step>

  <Step title="Attach a customer-managed key">
    To encrypt your data with your own key, select the key under **Encryption key**. You can select a key once you’ve [created and registered it](https://platform.claude.com/docs/en/manage-claude/cmek-claude-platform-on-aws). Attaching a key is permanent, so read the [limitations of customer-managed keys](https://platform.claude.com/docs/en/manage-claude/cmek#what-you-commit-to) before you save.

    A key also turns off some features. See [what changes with a key](https://platform.claude.com/docs/en/manage-claude/cmek-coverage-claude-platform#turned-off-or-changed).
  </Step>

  <Step title="Save">
    When you save, the Claude Console turns [Anthropic Human Review](https://platform.claude.com/docs/en/manage-claude/enterprise-frontier-safeguards/human-review-and-access-transparency#turn-off-anthropic-human-review) off for the workspace. With EFS, Anthropic Human Review is always off. Once the change takes effect, [a small, specialized team at Anthropic](https://platform.claude.com/docs/en/manage-claude/enterprise-frontier-safeguards/human-review-and-access-transparency#who-at-anthropic-can-access-your-data) no longer reviews the workspace’s new prompts and responses. From then on, reviewing [Safety Cases](https://platform.claude.com/docs/en/manage-claude/enterprise-frontier-safeguards/flagged-cases) is your team’s job.

    Turning on EFS also turns on [Access Transparency](https://platform.claude.com/docs/en/manage-claude/enterprise-frontier-safeguards/human-review-and-access-transparency#check-access-transparency) for the workspace unless it’s already on. You can’t turn Access Transparency off. If the Compliance API is off, Access Transparency can’t turn on, and Anthropic refuses the save.
  </Step>
</Steps>

## 3. Check your setup

Send test requests with no sensitive data to the workspace. New objects appear under `slab/` or `safeguards-data/slab/` in the bucket that you selected under **Sealed Safety Data storage**, once [your bucket selection takes effect](https://platform.claude.com/docs/en/manage-claude/enterprise-frontier-safeguards/external-storage?cloud=aws#how-long-changes-take). Wait 10 minutes after the first new object before you send real traffic. If another workspace already sends data to this bucket, new objects don’t show that this change took effect, so ask your Anthropic account team before you send real traffic.

On the [Workspaces](https://platform.claude.com/settings/workspaces) page, select the workspace and check that **Cases, transcripts** under **Data retention** shows the bucket that you selected under **Safety Case and Transcript storage**. If it’s missing or shows another bucket, contact your Anthropic account team before you send real traffic. If it reads **Not copied to your storage**, select your bucket under **Safety Case and Transcript storage** on the workspace’s [Data retention](https://platform.claude.com/data-controls/retention) page, and click **Save**.

## Check who reaches your bucket and key

To see who reaches your Amazon S3 bucket and your customer-managed key, check your own logs. If you find another caller, contact your Anthropic account team.

* **Amazon S3 bucket:** Open **Event history** in AWS CloudTrail in `us-east-2`, even if your bucket is in another region. Every `AssumeRole` call into the IAM roles that your setup created should come from the Anthropic AWS account that your setup file named. The Claude Console’s setup files name account `804820989669`. To log reads, writes, and deletes of objects too, see [Anthropic’s calls in AWS CloudTrail](https://platform.claude.com/docs/en/manage-claude/enterprise-frontier-safeguards/external-storage-manage?cloud=aws#cloudtrail).
* **Customer-managed key:** Once [your key takes effect](https://platform.claude.com/docs/en/manage-claude/cmek-how-it-works#when-your-key-takes-effect), CloudTrail shows `Encrypt` or `Decrypt` calls on your key, but not one for each request. Every call outside your team should show `userIdentity.invokedBy` `aws-external-anthropic.amazonaws.com`, the AWS service principal that your key policy allows.

## IAM permissions

The IAM principal that you sign in with needs permission to set up storage. The `AnthropicFullAccess` policy includes it. In a policy of your own, allow these `aws-external-anthropic` actions on `Resource: "*"`:

* `RegisterAccountExternalStorage`: Connect a storage destination.
* `ActivateAccountExternalStorage`: Run **Test setup**.
* `GetAccountExternalStorage`: View a storage destination.
* `ListAccountExternalStorages`: List your storage destinations.
* `UpdateAccountExternalStorage`: Change a storage destination’s display name.
* `DeregisterAccountExternalStorage`: Delete a storage destination. This doesn’t delete your S3 bucket.
* `GetAccountPrograms`: See what Anthropic has approved for your organization.
* `GetAccountWorkspacePolicy`: See your organization’s policy for new workspaces.
* `UpdateAccountWorkspacePolicy`: Change your organization’s policy for new workspaces.
* `UpdateComplianceSettings`: Change the Compliance API setting.

Allow these actions even if [IAM actions for Claude Platform on AWS](https://platform.claude.com/docs/en/api/claude-platform-on-aws-iam-actions) doesn’t list them. That page lists the other actions that you need in parts 1 and 2:

* `AssumeConsole`
* `CreateWorkspace`
* `ListWorkspaces`
* `GetWorkspace`
* `UpdateWorkspace`
* `RegisterKey`
* `ListKeys`
* `GetKey`

Your IAM principal also needs two AWS STS actions: `sts:GetWebIdentityToken` and `sts:TagGetWebIdentityToken`. The `AnthropicFullAccess` policy includes both. If you use a policy of your own, grant both actions as shown in [IAM policies](https://platform.claude.com/docs/en/build-with-claude/claude-platform-on-aws#iam-policies).

To attach a key, you also need the [KMS permissions for that key](https://platform.claude.com/docs/en/manage-claude/cmek-claude-platform-on-aws#prerequisites).

## Next steps

<CardGroup cols={2}>
  <Card title="If your key stops working" icon="lock" href="https://platform.claude.com/docs/en/manage-claude/enterprise-frontier-safeguards/customer-managed-keys#if-your-key-stops-working">
    What happens to requests, and what to do.
  </Card>

  <Card title="If your bucket stops working" icon="database" href="https://platform.claude.com/docs/en/manage-claude/enterprise-frontier-safeguards/external-storage-manage#if-your-bucket-stops-working">
    What happens to your data, and how to recover.
  </Card>

  <Card title="Change or stop using your bucket" icon="sliders" href="https://platform.claude.com/docs/en/manage-claude/enterprise-frontier-safeguards/external-storage-manage#change-or-stop-using-your-bucket">
    Move to a new bucket or take a workspace off EFS.
  </Card>
</CardGroup>