---
title: Customer-owned storage
url: https://platform.claude.com/docs/en/manage-claude/enterprise-frontier-safeguards/customer-owned-storage
description: Keep data in a bucket in your own cloud account.
---

<Warning>
  Enterprise Frontier Safeguards is in beta. It’s available under your agreement with Anthropic, such as the Internal use only terms, the [Commercial Terms of Service](https://www.anthropic.com/legal/commercial-terms), and the [Service Specific Terms](https://www.anthropic.com/legal/service-specific-terms).
</Warning>

<Where cloud="aws" label="Claude Platform on AWS">

With Enterprise Frontier Safeguards (EFS), you bring your own storage and store your own data, under your own access policies and audit logging. Anthropic deletes prompts and responses promptly after the relevant response has been generated and they are written to your bucket. You provide storage for:

</Where>

<Where cloud="gcp" label="Claude Models on Google Cloud (Anthropic managed)">

Customer-owned storage keeps a workspace’s data in a bucket in your own cloud account, not in Anthropic-managed storage. Enterprise Frontier Safeguards (EFS) requires it for Sealed Safety Data. For Transcripts and Safety Cases, it’s required on [Claude Models on Google Cloud (Anthropic managed)](https://platform.claude.com/docs/en/build-with-claude/claude-models-on-google-cloud/anthropic-managed). Three categories of data can go into your bucket:

</Where>

<Where cloud="claude" label="Claude Platform">

Customer-owned storage keeps a workspace’s Sealed Safety Data and Transcripts in a bucket in your own cloud account, not in Anthropic-managed storage. Enterprise Frontier Safeguards (EFS) requires it for Sealed Safety Data. For Transcripts and Safety Cases, it’s optional on Claude Platform. Three categories of data can go into your bucket:

</Where>

* **[Sealed Safety Data](https://platform.claude.com/docs/en/manage-claude/enterprise-frontier-safeguards/customer-owned-storage#what-is-stored):** Prompts, responses, and model reasoning, encrypted in Anthropic’s format.
* **Transcript:** A readable copy of a prompt and response, for your team to read.
* **Safety Correspondence:** Safety Cases, Safety Notices, and your Safety Case Responses. Never prompts and responses. Your team reviews Safety Cases as [Review Safety Cases](https://platform.claude.com/docs/en/manage-claude/enterprise-frontier-safeguards/flagged-cases) describes.

<Where bucket="s3" label="Amazon S3">You create the Amazon S3 bucket, an encryption key, and roles in your own cloud account. The key encrypts the bucket, and the roles give Anthropic access to it.</Where> <Where bucket="gcs" label="Google Cloud Storage">You create the Google Cloud Storage bucket, an encryption key, custom roles, and grants to Anthropic’s accounts in your own cloud account. The key encrypts the bucket, and the grants give Anthropic access to it.</Where> <Where bucket="s3" label="Amazon S3">Your account’s logs record each time Anthropic assumes one of your roles (see [Anthropic’s calls in AWS CloudTrail](https://platform.claude.com/docs/en/manage-claude/enterprise-frontier-safeguards/external-storage-manage#cloudtrail)).</Where> You can remove Anthropic’s access. For Sealed Safety Data, requests in the affected workspace may then be refused until access is restored. <Where bucket="s3" label="Amazon S3">To remove it, follow the steps in [Stop using your bucket](https://platform.claude.com/docs/en/manage-claude/enterprise-frontier-safeguards/external-storage-manage#stop-using-your-bucket) in order.</Where> <Where bucket="gcs" label="Google Cloud Storage">To remove it, follow the steps in [Stop using your bucket](https://platform.claude.com/docs/en/manage-claude/enterprise-frontier-safeguards/external-storage#gcs-stop-using-your-bucket) in order.</Where>

Anthropic doesn’t charge for customer-owned storage, but your cloud provider bills you for storage, reads, writes, and key operations, plus any applicable network transfer.

<CardGroup cols={3}>
  <Where cloud="aws" label="Claude Platform on AWS">

  <Card title="Set up Enterprise Frontier Safeguards on Claude Platform on AWS" icon="settings" href="https://platform.claude.com/docs/en/manage-claude/enterprise-frontier-safeguards/setup-claude-platform-on-aws">
    Turn on Enterprise Frontier Safeguards for a workspace and choose its storage and key.
  </Card>

  </Where>

  <Where cloud="claude" label="Claude Platform">

  <Where bucket="s3" label="Amazon S3">

  <Card title="Set up customer-owned storage" icon="settings" href="https://platform.claude.com/docs/en/manage-claude/enterprise-frontier-safeguards/external-storage">
    Create your bucket, its key, and its roles, then connect them in the Claude Console.
  </Card>

  </Where>

  <Where bucket="gcs" label="Google Cloud Storage">

  <Card title="Set up customer-owned storage on Google Cloud Storage" icon="settings" href="https://platform.claude.com/docs/en/manage-claude/enterprise-frontier-safeguards/external-storage#google-cloud-storage">
    Create your bucket, its key, and its roles, then connect them in the Claude Console.
  </Card>

  </Where>

  </Where>

  <Where cloud="gcp" label="Claude Models on Google Cloud (Anthropic managed)">

  <Card title="Set up Enterprise Frontier Safeguards on Claude Models on Google Cloud (Anthropic managed)" icon="settings" href="https://platform.claude.com/docs/en/manage-claude/enterprise-frontier-safeguards/setup-claude-models-on-google-cloud-anthropic-managed">
    Turn on Enterprise Frontier Safeguards for a workspace and choose its storage and key.
  </Card>

  </Where>

  <Where bucket="s3" label="Amazon S3">

  <Card title="Manage customer-owned storage" icon="database" href="https://platform.claude.com/docs/en/manage-claude/enterprise-frontier-safeguards/external-storage-manage">
    Check your bucket’s status, fix a bucket that stops working, and change or stop using it.
  </Card>

  </Where>

  <Where bucket="gcs" label="Google Cloud Storage">

  <Card title="If your bucket stops working" icon="database" href="https://platform.claude.com/docs/en/manage-claude/enterprise-frontier-safeguards/external-storage#gcs-if-your-bucket-stops-working">
    Fix a bucket that stops working, or stop using it.
  </Card>

  </Where>

  <Where cloud="claude" label="Claude Platform">

  <Card title="Set up customer-owned storage with the Admin API" icon="code" href="https://platform.claude.com/docs/en/manage-claude/enterprise-frontier-safeguards/external-storage?method=api">
    Register, activate, and attach your bucket with the Admin API. You still get the setup file from the Claude Console.
  </Card>

  </Where>
</CardGroup>

## What’s stored, and where

The three data categories differ in who can read them and in what happens if Anthropic can’t write to your bucket. <Where cloud="claude" label="Claude Platform"><Where bucket="s3" label="Amazon S3">[Transcripts and Safety Cases in your bucket](https://platform.claude.com/docs/en/manage-claude/enterprise-frontier-safeguards/external-storage#case-and-transcript-bucket) says which buckets can receive Transcripts and Safety Cases.</Where> <Where bucket="gcs" label="Google Cloud Storage">[Use your Cloud Storage bucket in a workspace](https://platform.claude.com/docs/en/manage-claude/enterprise-frontier-safeguards/external-storage#gcs-use-your-bucket-in-a-workspace) says how to select your bucket for Transcripts and Safety Cases.</Where></Where> <Where cloud="aws" label="Claude Platform on AWS">EFS requires your bucket for Transcripts and Safety Cases too.</Where> <Where cloud="gcp" label="Claude Models on Google Cloud (Anthropic managed)">EFS requires your bucket for Transcripts and Safety Cases too.</Where>

| Data category | Who can read it | If Anthropic can’t write to your bucket |
| ----- | ----- | ----- |
| Sealed Safety Data: prompts, responses, and model reasoning, encrypted in Anthropic’s format. | Your team can’t read it, even in storage you own. It’s for automated safety monitoring. For the detail, see [When does automated safety monitoring access your data?](https://platform.claude.com/docs/en/manage-claude/enterprise-frontier-safeguards/human-review-and-access-transparency#who-at-anthropic-can-access-your-data) | <Where bucket="s3" label="Amazon S3">Requests to the workspace keep working during a [grace period of up to 24 hours](https://platform.claude.com/docs/en/manage-claude/enterprise-frontier-safeguards/external-storage-manage#if-your-bucket-stops-working). After that, Anthropic might refuse them. Anthropic retries writes for a limited time and doesn’t send that data to Anthropic-managed storage instead. Tell your Anthropic account team as soon as you notice a failure, because Anthropic deletes data that hasn’t reached your bucket. On Claude Platform, it deletes that data about 72 hours after the request. On any other platform, it can do so as early as about a day after the request.</Where> <Where bucket="gcs" label="Google Cloud Storage">Requests to the workspace keep working during a grace period of up to 24 hours. After that, Anthropic might refuse them. Anthropic retries a failed write. Restore your bucket within about 46 hours of the request and keep each workspace on it, or you can lose that data. Anthropic stops retrying by about 72 hours after the request, then deletes the data. Nobody can recover that data, and it doesn’t go to Anthropic-managed storage. Tell your Anthropic account team as soon as you notice a failure. See [If your bucket stops working](https://platform.claude.com/docs/en/manage-claude/enterprise-frontier-safeguards/external-storage#gcs-if-your-bucket-stops-working).</Where> |
| Transcripts of your prompts and responses. The Transcripts might include requests that never lead to a Safety Case, so plan who can read your bucket. | Your team. Anthropic writes them in a form your team can read. | <Where cloud="claude aws" label="Claude Platform or Claude Platform on AWS">A failure of this storage alone doesn’t block requests.</Where> You don’t receive Transcripts or Safety Cases there while Anthropic can’t write to it. |
| Safety Correspondence: Safety Cases, Safety Notices, and your Safety Case Responses. | Your team, and Anthropic (see the paragraph after this table). | The same as for Transcripts. |

Safety Cases, Safety Notices, and your Safety Case Responses (together, Safety Correspondence) never contain your prompts or responses. A Safety Case contains identifiers and details, such as status, timestamps, policy categories, any enforcement action taken, and references to the related Transcripts. <Where bucket="s3" label="Amazon S3">Anthropic can read Safety Cases and your Safety Case Responses in your bucket through [the review role](https://platform.claude.com/docs/en/manage-claude/enterprise-frontier-safeguards/external-storage#create-the-roles), but its identities can’t read your Transcripts or write or change your Safety Case Responses.</Where> <Where bucket="gcs" label="Google Cloud Storage">Anthropic can read Safety Cases and your Safety Case Responses in your bucket, but its identities can’t read your Transcripts or write or change your Safety Case Responses.</Where> Wherever your Safety Cases are delivered, Anthropic also keeps a record of Safety Correspondence, which authorized Anthropic personnel can read. That record doesn’t contain prompts or responses.

### The two storage settings

A workspace on the **Enterprise Frontier Safeguards** card has two storage settings:

* **Sealed Safety Data storage** sets where Anthropic sends Sealed Safety Data. It’s required, and it offers only your own storage.
* **Safety Case and Transcript storage** sets where Anthropic sends Transcripts and Safety Cases. <Where cloud="claude" label="Claude Platform">It’s optional. Without a bucket under it, your team gets Safety Cases only if your organization has [access to the Safety Cases API](https://platform.claude.com/docs/en/manage-claude/enterprise-frontier-safeguards/safety-cases-api#get-access). **Not copied to your storage** means that Anthropic doesn’t copy them to your storage. <Where bucket="s3" label="Amazon S3">If the bucket under **Sealed Safety Data storage** [can receive them](https://platform.claude.com/docs/en/manage-claude/enterprise-frontier-safeguards/external-storage#case-and-transcript-bucket), you can select it too, when you first save or later.</Where> <Where bucket="gcs" label="Google Cloud Storage">If the Data retention page shows that setting, you can select the same bucket when you first save or later. See [Use your Cloud Storage bucket in a workspace](https://platform.claude.com/docs/en/manage-claude/enterprise-frontier-safeguards/external-storage#gcs-use-your-bucket-in-a-workspace).</Where></Where> <Where cloud="aws" label="Claude Platform on AWS">EFS requires it. See [Set up Enterprise Frontier Safeguards on Claude Platform on AWS](https://platform.claude.com/docs/en/manage-claude/enterprise-frontier-safeguards/setup-claude-platform-on-aws). **Not copied to your storage** means that Anthropic doesn’t copy them to your storage.</Where> <Where cloud="gcp" label="Claude Models on Google Cloud (Anthropic managed)">EFS requires it. See [Set up Enterprise Frontier Safeguards on Claude Models on Google Cloud (Anthropic managed)](https://platform.claude.com/docs/en/manage-claude/enterprise-frontier-safeguards/setup-claude-models-on-google-cloud-anthropic-managed). **Not copied to your storage** means that Anthropic doesn’t copy them to your storage.</Where>

Transcripts and Safety Cases go to the same bucket, and you can’t choose one without the other.

### How long Sealed Safety Data stays

<Where cloud="claude" label="Claude Platform">

Sealed Safety Data stays in your bucket for a limited number of days after you send the request. That time is the retention period, and it’s up to 28 days.

</Where>

<Where cloud="gcp" label="Claude Models on Google Cloud (Anthropic managed)">

Sealed Safety Data stays in your bucket for a limited number of days after you send the request. That time is the retention period, and it’s up to 28 days.

</Where>

<Where cloud="aws" label="Claude Platform on AWS">

The retention period for Sealed Safety Data is up to 28 days after you send the request.

</Where>

<Where bucket="gcs" label="Google Cloud Storage">

Your bucket’s own lifecycle rules delete each object of Sealed Safety Data after it’s 28 days old and permanently remove it at least a day later.

</Where>

<Where bucket="s3" label="Amazon S3">

<Where cloud="claude" label="Claude Platform">

Anthropic deletes an object from your bucket once everything in it is past the retention period. You don’t set up any cleanup. [Old versions and some objects stay longer](https://platform.claude.com/docs/en/manage-claude/enterprise-frontier-safeguards/external-storage-manage#what-removes-data).

</Where>

</Where>