---
title: Manage customer-owned storage
url: https://platform.claude.com/docs/en/manage-claude/enterprise-frontier-safeguards/external-storage-manage
description: Check your bucket's status, fix the bucket if it stops working, and change or stop using it.
---

<Warning>
  Enterprise Frontier Safeguards is in beta. It’s available under your agreement with Anthropic, such as the Internal use only terms, the [Commercial Terms of Service](https://www.anthropic.com/legal/commercial-terms), and the [Service Specific Terms](https://www.anthropic.com/legal/service-specific-terms).
</Warning>

Use this page after a workspace uses [customer-owned storage](https://platform.claude.com/docs/en/manage-claude/enterprise-frontier-safeguards/customer-owned-storage) with [Enterprise Frontier Safeguards](https://platform.claude.com/docs/en/manage-claude/enterprise-frontier-safeguards/overview) (EFS). It covers how to check your bucket’s status, fix the bucket if it stops working, and change or stop using it.

## Bucket statuses

Find each bucket’s status under **Storage destinations** on the [Data retention](https://platform.claude.com/data-controls/retention) page in the Claude Console, with **Organization** selected at the top:

| Status | Meaning |
| ----- | ----- |
| **Needs setup** | <Where bucket="s3" label="Amazon S3">[**Test setup**](https://platform.claude.com/docs/en/manage-claude/enterprise-frontier-safeguards/external-storage#test-the-setup)</Where> <Where bucket="gcs" label="Google Cloud Storage">[**Test setup**](https://platform.claude.com/docs/en/manage-claude/enterprise-frontier-safeguards/external-storage#gcs-create-the-bucket)</Where> hasn’t passed. |
| **Ready** | Your bucket passed **Test setup**, and no workspace uses it. |
| **Active** | A workspace is set to use it. |
| **Failed last check** | The most recent check didn’t pass. See [If your bucket stops working](https://platform.claude.com/docs/en/manage-claude/enterprise-frontier-safeguards/external-storage-manage#if-your-bucket-stops-working). |
| **Draining** | No workspace uses it now, but one did. <Where bucket="s3" label="Amazon S3">[Keep your bucket, and Anthropic’s access to it](https://platform.claude.com/docs/en/manage-claude/enterprise-frontier-safeguards/external-storage-manage#change-or-stop-using-your-bucket).</Where> <Where bucket="gcs" label="Google Cloud Storage">[Keep your bucket, and Anthropic’s access to it](https://platform.claude.com/docs/en/manage-claude/enterprise-frontier-safeguards/external-storage#gcs-stop-using-your-bucket).</Where> |
| **Deleting** | <Where bucket="s3" label="Amazon S3">Anthropic is [finishing a delete](https://platform.claude.com/docs/en/manage-claude/enterprise-frontier-safeguards/external-storage-manage#delete-a-storage-destination) of this storage destination.</Where> <Where bucket="gcs" label="Google Cloud Storage">Anthropic is finishing a delete of this storage destination.</Where> You can’t use it. |

Anthropic checks a bucket before a workspace first uses it. Once a day, Anthropic also checks each bucket that a workspace uses or that shows as **Draining**. The daily check can pass while your bucket’s IAM roles for [Transcripts and Safety Cases](https://platform.claude.com/docs/en/manage-claude/enterprise-frontier-safeguards/customer-owned-storage) fail.

If the daily check is inconclusive, the status and the last-checked time don’t change, even if your bucket has stopped working. A **Draining** bucket stays **Draining** even if it fails the check.

If a check fails, even for a **Draining** bucket, Anthropic usually emails the members of your organization who can manage encryption keys. On [Claude Models on Google Cloud (Anthropic managed)](https://platform.claude.com/docs/en/build-with-claude/claude-models-on-google-cloud/anthropic-managed#set-up-your-account) and [Claude Platform on AWS](https://platform.claude.com/docs/en/build-with-claude/claude-platform-on-aws#set-up-your-account), Anthropic instead usually emails the person who completed your organization’s setup.

<Where method="api" label="Admin API">

<Where bucket="s3" label="Amazon S3">

## Check your bucket

These Admin API requests use the credentials in [Authenticate your requests](https://platform.claude.com/docs/en/manage-claude/enterprise-frontier-safeguards/external-storage#api-authenticate) on Set up customer-owned storage.

Get one bucket to see its status:

<CodeGroup>
  ```bash cURL
  curl https://api.anthropic.com/v1/organizations/external_storage/estrg_01SDCCSbTxrXDpWc1phhtcfK \
    -H "authorization: Bearer $ANTHROPIC_AUTH_TOKEN" \
    -H "anthropic-version: 2026-10-21" \
    -H "anthropic-beta: efs-2026-10-01"
  ```

  ```bash CLI
  ant beta:organization:external-storage retrieve \
    --external-storage-id estrg_01SDCCSbTxrXDpWc1phhtcfK
  ```

  ```python Python
  client = anthropic.Anthropic()

  storage = client.beta.organization.external_storage.retrieve(
      "estrg_01SDCCSbTxrXDpWc1phhtcfK"
  )

  print(f"status: {storage.status.type}")
  ```

  ```typescript TypeScript
  const client = new Anthropic();

  const storage = await client.beta.organization.externalStorage.retrieve(
    "estrg_01SDCCSbTxrXDpWc1phhtcfK"
  );

  console.log(`status: ${storage.status.type}`);
  ```

  ```csharp C#
  AnthropicClient client = new();

  var storage = await client.Beta.Organization.ExternalStorage.Retrieve(
      "estrg_01SDCCSbTxrXDpWc1phhtcfK"
  );

  Console.WriteLine($"status: {storage.Status.Type.Raw()}");
  ```

  ```go Go
  client := anthropic.NewClient()

  storage, err := client.Beta.Organization.ExternalStorage.Get(
  	context.Background(),
  	"estrg_01SDCCSbTxrXDpWc1phhtcfK",
  	anthropic.BetaOrganizationExternalStorageGetParams{},
  )
  if err != nil {
  	log.Fatal(err)
  }

  fmt.Printf("status: %s\n", storage.Status.Type)
  ```

  ```java Java
  AnthropicClient client = AnthropicOkHttpClient.fromEnv();

  var storage = client.beta().organization().externalStorage()
      .retrieve("estrg_01SDCCSbTxrXDpWc1phhtcfK");

  IO.println("status: " + storage.status().type());
  ```

  ```php PHP
  $client = new Client();

  $storage = $client->beta->organization->externalStorage->retrieve(
      externalStorageID: 'estrg_01SDCCSbTxrXDpWc1phhtcfK',
  );

  echo "status: {$storage->status->type}\n";
  ```

  ```ruby Ruby
  client = Anthropic::Client.new

  storage = client.beta.organization.external_storage.retrieve("estrg_01SDCCSbTxrXDpWc1phhtcfK")

  puts "status: #{storage.status.type}"
  ```

  ```rust Rust
  // cargo add anthropic --features admin
  let client = Client::from_env()?;

  let external_storage = client.beta().organization().external_storage();
  let storage = external_storage
      .retrieve("estrg_01SDCCSbTxrXDpWc1phhtcfK")
      .await?;

  println!("status: {}", storage.status.kind());
  ```
</CodeGroup>

To list all your buckets, call `GET /v1/organizations/external_storage`. Results come newest first, 20 per page, or up to 1,000 per page if you pass `?limit=`. To get the next page, pass the response’s `next_page` as `?page=`.

`status.type` tells you where your bucket is in its lifecycle. Each value matches a status the Claude Console shows under [Bucket statuses](https://platform.claude.com/docs/en/manage-claude/enterprise-frontier-safeguards/external-storage-manage#bucket-health):

| API status | Console status | Meaning |
| ----- | ----- | ----- |
| `pending_configuration` | Needs setup | Registered, not yet activated. |
| `available` | Ready | Activated, and no workspace uses it. |
| `active` | Active | At least one workspace is set to use it. |
| `draining` | Draining | No workspace uses it now, but at least one did before. Keep your bucket, and Anthropic’s access to it, as [Change or stop using your bucket](https://platform.claude.com/docs/en/manage-claude/enterprise-frontier-safeguards/external-storage-manage#change-or-stop-using-your-bucket) describes. |

For `available`, `active`, and `draining`, `status` also has two fields. `healthy` says whether your bucket passed its latest check, and `last_checked_at` says when that check ran. For `draining`, it also has `removal_started`, which is `true` once a delete has begun. The Claude Console then shows **Deleting**. For `available` and `active`, a `healthy` value of `false` shows as **Failed last check** in the Claude Console. See [If your bucket stops working](https://platform.claude.com/docs/en/manage-claude/enterprise-frontier-safeguards/external-storage-manage#if-your-bucket-stops-working).

`healthy` and `last_checked_at` are set when your bucket is activated, and when it passes Anthropic’s check before it’s attached as `safeguards_storage`. On Claude Platform, the daily check also sets them when it reaches a result (see [Bucket statuses](https://platform.claude.com/docs/en/manage-claude/enterprise-frontier-safeguards/external-storage-manage#bucket-health)). If a day’s check reaches no result, they stay as they were, so `healthy` can stay `true` even if your bucket stops working. Don’t rely on these fields alone. To notice a failure, watch for new objects under `slab/` or `safeguards-data/slab/` while you send requests.

</Where>

</Where>

## If your bucket stops working

<Where bucket="s3" label="Amazon S3">

To fix a bucket that stops working, check [your bucket’s status](https://platform.claude.com/docs/en/manage-claude/enterprise-frontier-safeguards/external-storage-manage#bucket-health), then restore your bucket or its IAM roles as this section describes.

If you selected your storage destination for a workspace in the last few hours and nothing has arrived under `slab/` or `safeguards-data/slab/`, [the change might not have taken effect](https://platform.claude.com/docs/en/manage-claude/enterprise-frontier-safeguards/external-storage#how-long-changes-take).

While Anthropic can’t write to a bucket that holds [Sealed Safety Data](https://platform.claude.com/docs/en/manage-claude/enterprise-frontier-safeguards/customer-owned-storage#what-is-stored), the following happens:

* **Requests:** Requests keep working during a grace period of up to 24 hours. After that, Anthropic might refuse requests to the workspace.
* **Your Sealed Safety Data:** Anthropic retries writes for a limited time. It doesn’t send the data to Anthropic-managed storage instead.

To avoid losing data, keep the following in mind:

* To notice a failure, watch for new objects under `slab/` or `safeguards-data/slab/` while you send requests. Don’t wait for an email about a failure, and don’t rely on [your bucket’s status](https://platform.claude.com/docs/en/manage-claude/enterprise-frontier-safeguards/external-storage-manage#bucket-health) alone.
* Restore your bucket as soon as you can. If Anthropic can’t write to your bucket for more than about an hour, tell your Anthropic account team at once, and again when your bucket works. After you restore your bucket, Anthropic has to run a recovery, which isn’t guaranteed to succeed.
* On Claude Platform, about 72 hours after Sealed Safety Data was sent, Anthropic deletes whatever it hasn’t recovered. On Claude Platform on AWS, the time can be shorter, so tell your Anthropic account team as soon as you notice a failure.

How you restore your bucket depends on what changed:

* **The IAM roles:** If something removed Anthropic’s access to your bucket, restore the roles exactly as they were.

  * **CloudFormation:** Don’t delete or update your stack, and don’t create a second stack for this bucket. Instead, contact your Anthropic account team at once.
  * **Terraform:** Run the apply command from the header of your bucket’s Terraform file again, in the same folder as before, with the same region and values. If you don’t have the folder, contact your Anthropic account team at once.
  * **Your own tooling:** Create the roles again with the same names, and with the trust policies and permissions in the file from the **Connect storage** dialog. If you didn’t keep that file, contact your Anthropic account team.

* **Your bucket’s KMS key, if someone disabled it:** Enable it again.

* **Your bucket’s KMS key, if someone scheduled its deletion:** Cancel the deletion before the chosen waiting period of 7 to 30 days ends. Then, enable the key, because AWS leaves it disabled. After the waiting period, AWS KMS deletes the key, and nobody can read what it encrypted.

* **An AWS organization policy:** If a policy now keeps Anthropic out, [add Anthropic’s AWS account to it](https://platform.claude.com/docs/en/manage-claude/enterprise-frontier-safeguards/external-storage#add-anthropic-to-the-rcp).

* **Your customer-managed key, if the workspace has one:** Follow [If your key stops working](https://platform.claude.com/docs/en/manage-claude/enterprise-frontier-safeguards/customer-managed-keys#if-your-key-stops-working).

If your roles have fixed names, such as `anthropic-efs-ingest`, restore that same setup, as this list describes. Don’t move it to a different setup file. For reference, use the file you deployed.

</Where>

<Where bucket="gcs" label="Google Cloud Storage">

See [If your Cloud Storage bucket stops working](https://platform.claude.com/docs/en/manage-claude/enterprise-frontier-safeguards/external-storage#gcs-if-your-bucket-stops-working).<Where method="api" label="Admin API"> To get your bucket’s status, see [Check your bucket’s status](https://platform.claude.com/docs/en/manage-claude/enterprise-frontier-safeguards/external-storage#gcs-api-check).</Where>

</Where>

## Change or stop using your bucket

<Where bucket="s3" label="Amazon S3">

To move to a new bucket or to stop using your bucket, follow the steps in this section. Either way, keep your old bucket, and Anthropic’s access to it, until everything in your bucket is past [the retention period](https://platform.claude.com/docs/en/manage-claude/enterprise-frontier-safeguards/customer-owned-storage#retention-period) and your bucket is no longer listed under [**Storage destinations**](https://platform.claude.com/docs/en/manage-claude/enterprise-frontier-safeguards/external-storage-manage#bucket-health). [Some objects stay in your bucket](https://platform.claude.com/docs/en/manage-claude/enterprise-frontier-safeguards/external-storage-manage#what-removes-data) after that.

Before you change or remove a workspace’s bucket, [respond to its open Safety Cases](https://platform.claude.com/docs/en/manage-claude/enterprise-frontier-safeguards/flagged-cases#respond-to-a-case) and [wait until they close](https://platform.claude.com/docs/en/manage-claude/enterprise-frontier-safeguards/flagged-cases#after-you-respond). If you change or remove the bucket first, Anthropic might not read your [response file](https://platform.claude.com/docs/en/manage-claude/enterprise-frontier-safeguards/safety-case-files#response-file).

While your bucket shows as **Draining**, keep the bucket, its versioning, its lifecycle rules, its KMS key, and its IAM roles in place. **Draining** doesn’t end by itself. It ends when you [delete the storage destination](https://platform.claude.com/docs/en/manage-claude/enterprise-frontier-safeguards/external-storage-manage#delete-a-storage-destination) or select the bucket for a workspace again. If you can’t delete it, talk to your Anthropic account team before you remove Anthropic’s access. On Claude Platform on AWS, you can’t delete a storage destination once a workspace has used it, so it keeps showing as **Draining**. Plan to keep your bucket and Anthropic’s access to it.

For as long as you keep your bucket, don’t disable its KMS key or schedule the key’s deletion. If you do, writes to your bucket and reads from it start to fail, so [restore the key](https://platform.claude.com/docs/en/manage-claude/enterprise-frontier-safeguards/external-storage-manage#if-your-bucket-stops-working).

If you delete a bucket that a workspace has used, don’t create it again under the same name while its storage destination is listed. [Set up a new bucket](https://platform.claude.com/docs/en/manage-claude/enterprise-frontier-safeguards/external-storage-manage#change-your-bucket) with a new name instead.

### Change your bucket

To move your workspaces to a new bucket, follow these steps. To move to a Google Cloud Storage bucket instead, talk to your Anthropic account team, because [Anthropic limits the number of buckets](https://platform.claude.com/docs/en/manage-claude/enterprise-frontier-safeguards/external-storage#gcs-use-your-bucket-in-a-workspace). On Claude Platform on AWS, ask your Anthropic account team before you change your bucket.

<Warning>
  The move doesn’t take effect right away, as [Confirm that the change took effect](https://platform.claude.com/docs/en/manage-claude/enterprise-frontier-safeguards/external-storage#how-long-changes-take) describes. New Sealed Safety Data can still go to your old bucket for a while, even after objects arrive in your new one. Keep your old bucket, and Anthropic’s access to it, as [Change or stop using your bucket](https://platform.claude.com/docs/en/manage-claude/enterprise-frontier-safeguards/external-storage-manage#change-or-stop-using-your-bucket) describes. If you remove either early, you can lose new data.
</Warning>

1. [Create and connect your new bucket](https://platform.claude.com/docs/en/manage-claude/enterprise-frontier-safeguards/external-storage#create-the-bucket-and-roles). Create it with a stack of its own or, with Terraform, in a folder of its own. Don’t update your existing stack to point at a new bucket, or Anthropic loses access to your old bucket while it still holds your data.
2. In each workspace that uses your old bucket, [select your new bucket](https://platform.claude.com/docs/en/manage-claude/enterprise-frontier-safeguards/setup-console#turn-on-efs-for-a-workspace) under **Sealed Safety Data storage** in the Claude Console. Don’t take your old bucket off the workspace first, or new Sealed Safety Data can go to Anthropic-managed storage. If the workspace also uses your old bucket under **Safety Case and Transcript storage**, select your new bucket under that setting too. Then, save.

<Where method="api" label="Admin API">

At step 1, [register](https://platform.claude.com/docs/en/manage-claude/enterprise-frontier-safeguards/external-storage#api-register) and [activate](https://platform.claude.com/docs/en/manage-claude/enterprise-frontier-safeguards/external-storage#api-activate) your new bucket. At step 2, [send the attach request](https://platform.claude.com/docs/en/manage-claude/enterprise-frontier-safeguards/external-storage#api-attach) with your new bucket’s ID instead. If `transcripts_storage` names your old bucket, set it to the new bucket’s ID in the same request.

</Where>

<Where method="console" label="Claude Console">

### Stop using your bucket

To stop using your bucket, take it off each workspace first, and remove Anthropic’s access to your bucket last. A workspace that stops sending Sealed Safety Data to your bucket leaves EFS.

<Steps>
  <Step title="Take your bucket off each workspace">
    On the workspace’s [Data retention](https://platform.claude.com/data-controls/retention) page, select a card other than **Enterprise Frontier Safeguards**, and save. By default, the **Anthropic managed** card turns [Anthropic Human Review](https://platform.claude.com/docs/en/manage-claude/enterprise-frontier-safeguards/human-review-and-access-transparency#turn-off-anthropic-human-review) back on. The [Glossary](https://platform.claude.com/docs/en/manage-claude/enterprise-frontier-safeguards/faq#glossary) describes each card.

    To stop only Transcripts and Safety Cases, select **Not copied to your storage** under **Safety Case and Transcript storage** instead. If the bucket still receives Sealed Safety Data, don’t follow the rest of these steps.
  </Step>

  <Step title="Keep your bucket while it drains">
    Once you’ve taken it off every workspace, your bucket shows as **Draining** in **Storage destinations**. Keep your bucket, and Anthropic’s access to it, while the status is **Draining**. To end **Draining**, [delete the storage destination](https://platform.claude.com/docs/en/manage-claude/enterprise-frontier-safeguards/external-storage-manage#delete-a-storage-destination). On Claude Platform on AWS, your bucket stays **Draining**, so plan to keep it and Anthropic’s access to it. Don’t do the next step until the delete finishes or your Anthropic account team tells you to. Transcripts and Safety Cases already in your bucket stay there until your bucket’s lifecycle rules expire them. See [What’s in the bucket](https://platform.claude.com/docs/en/manage-claude/enterprise-frontier-safeguards/safety-case-files#whats-in-the-bucket).
  </Step>

  <Step title="Remove Anthropic’s access">
    To remove Anthropic’s access, remove your bucket’s IAM roles with the tool you used to create them. After you remove Anthropic’s access, Sealed Safety Data stays in your bucket until you delete it.

    <Tabs>
      <Tab title="CloudFormation">
        Delete your bucket’s stack. The stack’s name is in your deploy command: `anthropic-storage-<RoleDigest>`, or `anthropic-storage-<organization ID>` for a setup with fixed role names. Deleting the stack keeps your bucket and its key.
      </Tab>

      <Tab title="Terraform">
        Remove only your bucket’s roles and their policies, so that you keep your data. In the folder that holds your bucket’s Terraform file, run the removal command from the Terraform file’s header with the region and the values you used at setup.

        Expect warnings about `-target`. Check that every resource that the plan lists is an `aws_iam_role` or an `aws_iam_role_policy`, then type `yes`. A later apply creates the roles again.
      </Tab>

      <Tab title="Your own tooling">
        Delete that bucket’s IAM roles.
      </Tab>
    </Tabs>

    <Warning>
      Once the roles are gone, don’t select your bucket for a workspace again until they’re back. On Claude Platform on AWS, or if your roles have fixed names, Anthropic doesn’t check a **Draining** bucket before the save, so the save can succeed even though Anthropic can’t write to your bucket. If you used CloudFormation, deploying the template again doesn’t restore Anthropic’s access, so contact your Anthropic account team before you select your bucket.
    </Warning>
  </Step>
</Steps>

</Where>

<Where method="api" label="Admin API">

### Stop using your bucket

These Admin API requests use the credentials in [Authenticate your requests](https://platform.claude.com/docs/en/manage-claude/enterprise-frontier-safeguards/external-storage#api-authenticate) on Set up customer-owned storage.

To stop using your bucket, follow these steps in order:

1. Detach your bucket from each workspace.
2. Keep your bucket while it drains.
3. Delete its External Storage.
4. [Remove Anthropic’s access](https://platform.claude.com/docs/en/manage-claude/enterprise-frontier-safeguards/external-storage-manage#api-remove-access).

To detach your bucket from a workspace, set each storage field that names your bucket to type `internal`. The fields are `inference_data_privacy.safeguards_storage` and `inference_data_privacy.transcripts_storage`, and you can set both in the same request. If you set `safeguards_storage` to type `internal`, the workspace comes off EFS. Once the change takes effect, its new Sealed Safety Data goes to Anthropic-managed storage, unless the workspace returns to Legacy Zero Data Retention (ZDR). Anthropic might refuse a detach that leaves [Anthropic Human Review](https://platform.claude.com/docs/en/manage-claude/enterprise-frontier-safeguards/human-review-and-access-transparency#turn-off-anthropic-human-review) off. So, the following request also sets `inference_data_privacy.human_review` to type `enabled`, which turns Anthropic Human Review back on:

<CodeGroup>
  ```bash cURL
  curl https://api.anthropic.com/v1/organizations/workspaces/wrkspc_01JwQvzr7rXLA5AGx3HKfFUJ \
    -H "authorization: Bearer $ANTHROPIC_AUTH_TOKEN" \
    -H "anthropic-version: 2026-10-21" \
    -H "anthropic-beta: efs-2026-10-01" \
    -H "content-type: application/json" \
    -d '{
      "inference_data_privacy": {
        "safeguards_storage": {
          "type": "internal"
        },
        "human_review": {
          "type": "enabled"
        }
      }
    }'
  ```

  ```bash CLI
  ant beta:organization:workspaces update \
    --workspace-id wrkspc_01JwQvzr7rXLA5AGx3HKfFUJ \
    --beta efs-2026-10-01 <<YAML
  inference_data_privacy:
    safeguards_storage:
      type: internal
    human_review:
      type: enabled
  YAML
  ```

  ```python Python
  client = anthropic.Anthropic()

  workspace = client.beta.organization.workspaces.update(
      "wrkspc_01JwQvzr7rXLA5AGx3HKfFUJ",
      inference_data_privacy={
          "safeguards_storage": {"type": "internal"},
          "human_review": {"type": "enabled"},
      },
      betas=["efs-2026-10-01"],
  )

  privacy = workspace.inference_data_privacy
  if privacy and privacy.safeguards_storage:
      print(f"safeguards_storage: {privacy.safeguards_storage.type}")
  ```

  ```typescript TypeScript
  const client = new Anthropic();

  const workspace = await client.beta.organization.workspaces.update(
    "wrkspc_01JwQvzr7rXLA5AGx3HKfFUJ",
    {
      inference_data_privacy: {
        safeguards_storage: { type: "internal" },
        human_review: { type: "enabled" }
      },
      betas: ["efs-2026-10-01"]
    }
  );

  const type = workspace.inference_data_privacy?.safeguards_storage?.type;
  console.log(`safeguards_storage: ${type}`);
  ```

  ```csharp C#
  using Anthropic.Models.Beta.Organization.Workspaces;

  AnthropicClient client = new();

  var workspace = await client.Beta.Organization.Workspaces.Update(
      "wrkspc_01JwQvzr7rXLA5AGx3HKfFUJ",
      new()
      {
          InferenceDataPrivacy = new()
          {
              SafeguardsStorage = new BetaInternalStorageParam(),
              HumanReview = new() { Type = BetaAnthropicHumanReviewParamType.Enabled },
          },
          Betas = ["efs-2026-10-01"],
      }
  );

  var type = workspace.InferenceDataPrivacy?.SafeguardsStorage?.Type.Raw();
  Console.WriteLine($"safeguards_storage: {type}");
  ```

  ```go Go
  client := anthropic.NewClient()

  internal := anthropic.NewBetaInternalStorageParam()
  workspace, err := client.Beta.Organization.Workspaces.Update(
  	context.Background(),
  	"wrkspc_01JwQvzr7rXLA5AGx3HKfFUJ",
  	anthropic.BetaOrganizationWorkspaceUpdateParams{
  		InferenceDataPrivacy: anthropic.BetaInferenceDataPrivacyUpdateParam{
  			SafeguardsStorage: anthropic.BetaStorageMemberParamUnion{OfInternal: &internal},
  			HumanReview: anthropic.BetaAnthropicHumanReviewParam{
  				Type: anthropic.BetaAnthropicHumanReviewParamTypeEnabled,
  			},
  		},
  		Betas: []anthropic.AnthropicBeta{"efs-2026-10-01"},
  	},
  )
  if err != nil {
  	log.Fatal(err)
  }

  fmt.Printf("safeguards_storage: %s\n", workspace.InferenceDataPrivacy.SafeguardsStorage.Type)
  ```

  ```java Java
  import com.anthropic.models.beta.organization.workspaces.BetaAnthropicHumanReviewParam;
  import com.anthropic.models.beta.organization.workspaces.BetaInferenceDataPrivacyUpdateParam;
  import com.anthropic.models.beta.organization.workspaces.BetaInternalStorageParam;
  import com.anthropic.models.beta.organization.workspaces.WorkspaceUpdateParams;

  void main() {
      AnthropicClient client = AnthropicOkHttpClient.fromEnv();

      var params = WorkspaceUpdateParams.builder()
          .inferenceDataPrivacy(BetaInferenceDataPrivacyUpdateParam.builder()
              .safeguardsStorage(BetaInternalStorageParam.builder().build())
              .humanReview(BetaAnthropicHumanReviewParam.builder()
                  .type(BetaAnthropicHumanReviewParam.Type.ENABLED)
                  .build())
              .build())
          .addBeta("efs-2026-10-01")
          .build();
      var workspace = client.beta().organization().workspaces()
          .update("wrkspc_01JwQvzr7rXLA5AGx3HKfFUJ", params);

      IO.println("safeguards_storage: " + workspace.inferenceDataPrivacy()
          .flatMap(privacy -> privacy.safeguardsStorage())
          .map(storage -> storage.type().asString())
          .orElse(null));
  }
  ```

  ```php PHP
  $client = new Client();

  $workspace = $client->beta->organization->workspaces->update(
      workspaceID: 'wrkspc_01JwQvzr7rXLA5AGx3HKfFUJ',
      inferenceDataPrivacy: [
          'safeguardsStorage' => ['type' => 'internal'],
          'humanReview' => ['type' => 'enabled'],
      ],
      betas: ['efs-2026-10-01'],
  );

  echo "safeguards_storage: {$workspace->inferenceDataPrivacy?->safeguardsStorage?->type}\n";
  ```

  ```ruby Ruby
  client = Anthropic::Client.new

  workspace = client.beta.organization.workspaces.update(
    "wrkspc_01JwQvzr7rXLA5AGx3HKfFUJ",
    inference_data_privacy: {
      safeguards_storage: {
        type: :internal
      },
      human_review: {
        type: :enabled
      }
    },
    betas: ["efs-2026-10-01"]
  )

  puts "safeguards_storage: #{workspace.inference_data_privacy&.safeguards_storage&.type}"
  ```

  ```rust Rust
  use anthropic::{
      Client,
      types::beta::{
          AnthropicBeta,
          organization::workspaces::{
              BetaAnthropicHumanReviewParam, BetaAnthropicHumanReviewParamType,
              BetaInferenceDataPrivacyUpdateParam, BetaStorageMemberParam, WorkspaceUpdateParams,
          },
      },
  };

  #[tokio::main]
  async fn main() -> anthropic::Result<()> {
      let client = Client::from_env()?;

      let storage = BetaStorageMemberParam::internal();
      let review = BetaAnthropicHumanReviewParam::new(BetaAnthropicHumanReviewParamType::Enabled);
      let privacy = BetaInferenceDataPrivacyUpdateParam::new()
          .safeguards_storage(storage)
          .human_review(review);
      let params = WorkspaceUpdateParams::new("wrkspc_01JwQvzr7rXLA5AGx3HKfFUJ")
          .inference_data_privacy(privacy)
          .add_beta(AnthropicBeta::Efs2026_10_01);
      let workspaces = client.beta().organization().workspaces();
      let workspace = workspaces.update(params).await?;

      if let Some(privacy) = workspace.inference_data_privacy
          && let Some(storage) = privacy.safeguards_storage
      {
          println!("safeguards_storage: {}", storage.kind());
      }
      Ok(())
  }
  ```
</CodeGroup>

If [your organization’s policy](https://platform.claude.com/docs/en/manage-claude/enterprise-frontier-safeguards/setup-console#set-organization-defaults) requires customer-owned storage or requires Anthropic Human Review to be off, Anthropic refuses this request with `workspace_policy_violation` for a workspace that keeps Sealed Safety Data. Change the policy first, then send the request.

Like an attach, a detach [doesn’t take effect right away](https://platform.claude.com/docs/en/manage-claude/enterprise-frontier-safeguards/external-storage#how-long-changes-take).

After the last detach, your bucket’s status becomes `draining`. The status doesn’t leave `draining` by itself. It leaves when you attach the bucket again or delete its External Storage. Keep your bucket and Anthropic’s access to it until the delete finishes. If you can’t delete the External Storage, talk to your Anthropic account team before you remove Anthropic’s access. [Delete a storage destination](https://platform.claude.com/docs/en/manage-claude/enterprise-frontier-safeguards/external-storage-manage#delete-a-storage-destination) says who can delete it and what to do first.

Then, delete your bucket’s External Storage. The External Storage is Anthropic’s record of your bucket, not your bucket itself. What happens depends on your bucket’s status:

* `pending_configuration` or `available`: Anthropic deletes the External Storage at once.
* `active`: Anthropic refuses the delete.
* `draining`: The first call returns a 400 error with `external_storage_in_use`. [Get the External Storage](https://platform.claude.com/docs/en/manage-claude/enterprise-frontier-safeguards/external-storage-manage#api-check). If `status.removal_started` is `false`, the error’s message says what to do. If it’s `true`, you can’t undo the removal. Send the delete again every few minutes until it succeeds, which can take about 30 minutes. If it’s still refused after an hour, contact your Anthropic account team. A 503 error means that nothing changed, so try again later.

If [your organization’s policy](https://platform.claude.com/docs/en/manage-claude/enterprise-frontier-safeguards/setup-console#set-organization-defaults) lists this bucket, Anthropic refuses the delete until you remove the bucket from the policy. Once a workspace has used your bucket, treat your bucket name, KMS key, and IAM roles as [tied to your organization](https://platform.claude.com/docs/en/manage-claude/enterprise-frontier-safeguards/external-storage#before-you-begin).

<CodeGroup>
  ```bash cURL
  curl -X DELETE https://api.anthropic.com/v1/organizations/external_storage/estrg_01SDCCSbTxrXDpWc1phhtcfK \
    -H "authorization: Bearer $ANTHROPIC_AUTH_TOKEN" \
    -H "anthropic-version: 2026-10-21" \
    -H "anthropic-beta: efs-2026-10-01"
  ```

  ```bash CLI
  ant beta:organization:external-storage delete \
    --external-storage-id estrg_01SDCCSbTxrXDpWc1phhtcfK
  ```

  ```python Python
  client = anthropic.Anthropic()

  deleted = client.beta.organization.external_storage.delete(
      "estrg_01SDCCSbTxrXDpWc1phhtcfK"
  )

  print(f"id: {deleted.id}")
  ```

  ```typescript TypeScript
  const client = new Anthropic();

  const deleted = await client.beta.organization.externalStorage.delete(
    "estrg_01SDCCSbTxrXDpWc1phhtcfK"
  );

  console.log(`id: ${deleted.id}`);
  ```

  ```csharp C#
  AnthropicClient client = new();

  var deleted = await client.Beta.Organization.ExternalStorage.Delete(
      "estrg_01SDCCSbTxrXDpWc1phhtcfK"
  );

  Console.WriteLine($"id: {deleted.ID}");
  ```

  ```go Go
  client := anthropic.NewClient()

  deleted, err := client.Beta.Organization.ExternalStorage.Delete(
  	context.Background(),
  	"estrg_01SDCCSbTxrXDpWc1phhtcfK",
  	anthropic.BetaOrganizationExternalStorageDeleteParams{},
  )
  if err != nil {
  	log.Fatal(err)
  }

  fmt.Printf("id: %s\n", deleted.ID)
  ```

  ```java Java
  AnthropicClient client = AnthropicOkHttpClient.fromEnv();

  var deleted = client.beta().organization().externalStorage()
      .delete("estrg_01SDCCSbTxrXDpWc1phhtcfK");

  IO.println("id: " + deleted.id());
  ```

  ```php PHP
  $client = new Client();

  $deleted = $client->beta->organization->externalStorage->delete(
      externalStorageID: 'estrg_01SDCCSbTxrXDpWc1phhtcfK',
  );

  echo "id: {$deleted->id}\n";
  ```

  ```ruby Ruby
  client = Anthropic::Client.new

  deleted = client.beta.organization.external_storage.delete("estrg_01SDCCSbTxrXDpWc1phhtcfK")

  puts "id: #{deleted.id}"
  ```

  ```rust Rust
  let client = Client::from_env()?;

  let external_storage = client.beta().organization().external_storage();
  let deleted = external_storage
      .delete("estrg_01SDCCSbTxrXDpWc1phhtcfK")
      .await?;

  println!("id: {}", deleted.external_storage_id);
  ```
</CodeGroup>

#### Remove Anthropic’s access

To remove Anthropic’s access, remove your bucket’s IAM roles with the tool you used to create them. After you remove Anthropic’s access, Sealed Safety Data stays in your bucket until you delete it. In a bucket that holds Transcripts and Safety Cases, the lifecycle rules keep expiring those files until you change the rules.

<Tabs>
  <Tab title="CloudFormation">
    Delete your bucket’s stack. The stack’s name is in your deploy command: `anthropic-storage-<RoleDigest>`, or `anthropic-storage-<organization ID>` for a setup with fixed role names. Deleting the stack keeps your bucket and its key.
  </Tab>

  <Tab title="Terraform">
    Remove only your bucket’s roles and their policies, so that you keep your data. In the folder that holds your bucket’s Terraform file, run the removal command from the Terraform file’s header with the region and the values you used at setup.

    Expect warnings about `-target`. Check that every resource that the plan lists is an `aws_iam_role` or an `aws_iam_role_policy`, then type `yes`. A later apply creates the roles again.

    `terraform destroy` without `-target` fails and destroys nothing, because the key, the bucket, its settings, and its bucket policy carry `prevent_destroy`.
  </Tab>

  <Tab title="Your own tooling">
    Delete that bucket’s IAM roles.
  </Tab>
</Tabs>

<Warning>
  Once the roles are gone, don’t select your bucket for a workspace again until they’re back. On Claude Platform on AWS, or if your roles have fixed names, Anthropic doesn’t check a **Draining** bucket before the save, so the save can succeed even though Anthropic can’t write to your bucket. If you used CloudFormation, deploying the template again doesn’t restore Anthropic’s access, so contact your Anthropic account team before you select your bucket.
</Warning>

</Where>

</Where>

<Where bucket="gcs" label="Google Cloud Storage">

Talk to your Anthropic account team before you move to a new bucket, because [Anthropic limits the number of buckets](https://platform.claude.com/docs/en/manage-claude/enterprise-frontier-safeguards/external-storage#gcs-use-your-bucket-in-a-workspace).

See [how to stop using your bucket](https://platform.claude.com/docs/en/manage-claude/enterprise-frontier-safeguards/external-storage#gcs-stop-using-your-bucket).

</Where>

<Where bucket="s3" label="Amazon S3">

## Delete a storage destination

To end Anthropic’s use of a bucket that shows as **Draining**, delete its storage destination. On Claude Platform on AWS, you can’t delete a storage destination once a workspace has used it. On Claude Platform, you can delete one for an Amazon S3 bucket only if Anthropic’s records show that your organization uses Claude for internal tools alone. If you can’t delete it, talk to your Anthropic account team before you remove Anthropic’s access. You can’t undo a delete.

<Where cloud="claude" label="Claude Platform">

Before you delete it, do the following:

* **Wait until `slab/` and `media/` are empty,** at the top of the bucket and under `safeguards-data/`. Most of what’s there leaves by itself a few days after [the retention period](https://platform.claude.com/docs/en/manage-claude/enterprise-frontier-safeguards/customer-owned-storage#retention-period) ends for the last data sent there. Don’t delete anything before then. You’d lose data, and Anthropic doesn’t warn you. If [objects stay](https://platform.claude.com/docs/en/manage-claude/enterprise-frontier-safeguards/external-storage-manage#what-removes-data) after that, delete them without a version ID. Old versions and delete markers count too, so wait for the lifecycle rules to clear them, at least 3 days after each delete.
* **Keep Anthropic’s access** until the delete finishes, because Anthropic looks in the bucket first.

<Warning>
  Deleting a storage destination removes nothing from your bucket. Transcripts, Safety Cases, and your team’s responses can still be there, and anyone with access to the bucket and its key can read them. Empty the bucket, including earlier file versions, before anyone uses it for customer-owned storage again.
</Warning>

<Where method="console" label="Claude Console">

Under **Storage destinations** on the [Data retention](https://platform.claude.com/data-controls/retention) page, select **Delete** in the row’s menu. If the Claude Console refuses the delete, its message says why. If the row is still listed after a few minutes, select **Finish deleting** in its menu. If it’s still listed after an hour, contact your Anthropic account team. Once the row has gone, follow the last step of [Stop using your bucket](https://platform.claude.com/docs/en/manage-claude/enterprise-frontier-safeguards/external-storage-manage#stop-using-your-bucket) to remove Anthropic’s access. You can then delete your bucket.

</Where>

<Where method="api" label="Admin API">

Send the delete request, as [Stop using your bucket](https://platform.claude.com/docs/en/manage-claude/enterprise-frontier-safeguards/external-storage-manage#api-stop) describes. It takes more than one call. Once it succeeds, [remove Anthropic’s access](https://platform.claude.com/docs/en/manage-claude/enterprise-frontier-safeguards/external-storage-manage#api-remove-access). You can then delete your bucket.

</Where>

</Where>

</Where>

## What removes data from your bucket

<Where bucket="s3" label="Amazon S3">

<Where cloud="claude" label="Claude Platform">

Anthropic deletes objects under `slab/` and `media/` through the [maintenance role](https://platform.claude.com/docs/en/manage-claude/enterprise-frontier-safeguards/external-storage#create-the-roles). Anthropic deletes an object under `slab/` only after everything in that object is past its retention period.

</Where>

If your bucket uses `safeguards-data/`, this section and [What protects object versions in your bucket](https://platform.claude.com/docs/en/manage-claude/enterprise-frontier-safeguards/external-storage-manage#what-protects-object-versions) apply to the same prefixes under `safeguards-data/`.

Because your bucket keeps versions, a delete by the maintenance role only adds a delete marker, and the old version stays. The lifecycle rules permanently delete each old version at least 3 days later, and then remove the delete marker.

Some objects stay in your bucket, because no lifecycle rule in the setup files deletes them:

* **Under `slab/`:** Anthropic looks through each day’s objects for ones to delete, but only for a limited number of days. An object that it hasn’t deleted by then stays in your bucket.
* **Under `slab-manifest/`:** Anthropic’s software never deletes objects under this prefix, so they build up.
* **Under `media/`:** An interrupted or repeated write can leave objects that Anthropic no longer tracks. They stay encrypted. A monthly cleanup looks for them, but it can leave them in place.

Leave the objects Anthropic writes as they are, including these leftover objects while a workspace uses your bucket. If you can’t keep them, contact your Anthropic account team, unless you’re [deleting the storage destination](https://platform.claude.com/docs/en/manage-claude/enterprise-frontier-safeguards/external-storage-manage#delete-a-storage-destination).

Change your bucket’s lifecycle rules only by setting [`ReviewExpiryDays`](https://platform.claude.com/docs/en/manage-claude/enterprise-frontier-safeguards/external-storage#template-reference). Don’t turn on S3 Object Lock or add a lifecycle rule that expires or archives objects. If you do, your bucket fails [**Test setup**](https://platform.claude.com/docs/en/manage-claude/enterprise-frontier-safeguards/external-storage#test-the-setup) and [Anthropic’s daily check](https://platform.claude.com/docs/en/manage-claude/enterprise-frontier-safeguards/external-storage-manage#bucket-health).

### What protects object versions in your bucket

Only the lifecycle rules can permanently delete an object version under `slab/`. This holds as long as versioning is on and the bucket policy keeps its `NobodyHardDeletesSlabVersions` statement. The statement denies `s3:DeleteObjectVersion` under `slab/` to every person and role, Anthropic’s included.

Anthropic’s roles can’t change the bucket policy, versioning, or the lifecycle rules.

The bucket policy has no statement like `NobodyHardDeletesSlabVersions` for other prefixes. The media-erasure role can permanently delete object versions under `media/`. The transcripts and review roles can permanently delete Transcripts, Safety Cases, summaries, and Safety Notices, but not your team’s responses.

</Where>

<Where bucket="gcs" label="Google Cloud Storage">

Your bucket’s own lifecycle rules delete each object of Sealed Safety Data after it’s 28 days old. Don’t change them.

</Where>

<Where bucket="s3" label="Amazon S3">

## Anthropic’s calls in AWS CloudTrail

Each time Anthropic assumes one of your roles, AWS CloudTrail records the call in your account. You can find those records in CloudTrail **Event history**:

* **Where to look:** Look in `us-east-2`. **Event history** shows one AWS region at a time and keeps those records for 90 days with no setup.
* **What a record shows:** Each record carries a source identity that names the kind of work, and every later call in that session carries it too.
* **What Event history leaves out:** **Event history** doesn’t show reads, writes, and deletes of objects, which are Amazon S3 data events. To have CloudTrail record them, turn on data event logging for your bucket. AWS charges for that logging.

### Calls from Test setup and the daily check

**Test setup** and the [daily check](https://platform.claude.com/docs/en/manage-claude/enterprise-frontier-safeguards/external-storage-manage#bucket-health) send requests with the external ID or the source identity missing or wrong. Your roles must refuse them, so those refusals are expected. If a role refuses a request that has your external ID and a source identity that the role accepts, that refusal isn’t expected. It might mean that [an AWS organization policy blocks Anthropic](https://platform.claude.com/docs/en/manage-claude/enterprise-frontier-safeguards/external-storage#if-an-aws-organization-policy-blocks-anthropic).

</Where>

<Where method="api" label="Admin API">

## Troubleshooting

<AccordionGroup>
  <Accordion title="Every setup request returns an error or says that inference_data_privacy isn’t a valid field">
    The requests that set up External Storage return an error until your organization has [access to Enterprise Frontier Safeguards](https://platform.claude.com/docs/en/manage-claude/enterprise-frontier-safeguards/setup-console#get-access). They also return one when they don’t send the beta header. With an access token, they also return one when the token lacks the `org:admin` scope. Without the header, the attach and detach requests return a different error, saying that `inference_data_privacy` isn’t a valid field. If that happens with access and the header in place, contact your Anthropic account team.
  </Accordion>

  <Accordion title="The activate request returns failed checks">
    <Where bucket="s3" label="Amazon S3">

    If a check fails, the request returns a 400 error with `error.details.error_code` set to `storage_verification_failed`. `error.details.failed_checks` lists each problem as an object with `check`, `role`, and `message`. Fix each problem that `failed_checks` lists and call activate again. The `already_registered` check has its own fix, later in this item.

    If the first `message` starts with “Anthropic could not assume the verify role”, check the following in order:

    1. Look at the names of your IAM roles. A new bucket whose roles have fixed names, such as `anthropic-efs-ingest`, fails this check. For such a bucket, delete this External Storage, [register a new bucket name](https://platform.claude.com/docs/en/manage-claude/enterprise-frontier-safeguards/external-storage#api-register), and use the file from [Get your setup file](https://platform.claude.com/docs/en/manage-claude/enterprise-frontier-safeguards/external-storage?method=api#get-the-setup-file).
    2. Otherwise, check that you created your setup from the file in [Get your setup file](https://platform.claude.com/docs/en/manage-claude/enterprise-frontier-safeguards/external-storage?method=api#get-the-setup-file).
    3. Check whether [an AWS organization policy is blocking Anthropic](https://platform.claude.com/docs/en/manage-claude/enterprise-frontier-safeguards/external-storage#if-an-aws-organization-policy-blocks-anthropic).

    If `failed_checks` holds one object with `check` set to `already_registered`, another Anthropic organization has used part of this setup, or the bucket name is in use in a different AWS account. External Storage of a deleted organization can still count as one of these uses.

    If another organization has used this AWS account, you can keep the account. First, check that you deployed the file from [Get your setup file](https://platform.claude.com/docs/en/manage-claude/enterprise-frontier-safeguards/external-storage?method=api#get-the-setup-file) for this bucket, then call activate again.

    If the check still fails, or no other organization has used this AWS account, use a new bucket name, with a key and roles of its own, and [register the new bucket](https://platform.claude.com/docs/en/manage-claude/enterprise-frontier-safeguards/external-storage#api-register). If the new bucket fails in the same way, tell your Anthropic account team.

    [The attach request](https://platform.claude.com/docs/en/manage-claude/enterprise-frontier-safeguards/external-storage#api-attach) can fail with the `already_registered` check too. If the check fails for `safeguards_storage`, the fix is the same. If the check fails for `transcripts_storage`, contact your Anthropic account team. If your roles have fixed names, an `already_registered` failure at attach can also mean that another organization has used this AWS account.

    If Anthropic refuses your bucket’s AWS account ID, bucket name, or region, the activate request returns a 400 error with no `error.details.error_code`. Its `message` says what to do.

    If the activate request or [the attach request](https://platform.claude.com/docs/en/manage-claude/enterprise-frontier-safeguards/external-storage#api-attach) returns a 503 error with no `error.details.error_code`, Anthropic couldn’t run its check, so try again in a few minutes. If it keeps happening, tell your Anthropic account team.

    </Where>

    <Where bucket="gcs" label="Google Cloud Storage">

    If a check fails, the request returns a 400 error with `error.details.error_code` set to `storage_verification_failed`. Do what each `message` in `error.details.failed_checks` says. If you apply again, wait 10 minutes. Then, send the request again. If a `message` says to create new External Storage, activate the new one instead. For common failures, see [If an apply or Test setup fails](https://platform.claude.com/docs/en/manage-claude/enterprise-frontier-safeguards/external-storage#if-an-apply-fails) and [Update a bucket from an earlier setup file](https://platform.claude.com/docs/en/manage-claude/enterprise-frontier-safeguards/external-storage#update-a-bucket).

    If Anthropic refuses your bucket’s region, project number, or bucket name, the request returns a 400 error with no `error.details.error_code`. Its `message` says what to do.

    If the request returns a 503 error with no `error.details.error_code`, Anthropic couldn’t run its check, so try again in a few minutes. If it keeps happening, tell your Anthropic account team.

    </Where>
  </Accordion>

  <Accordion title="The attach request returns an error about Anthropic’s approval">
    Anthropic can approve customer-owned storage for your whole organization or for chosen workspaces. This request can return two errors about that approval, and in both cases nothing changes. Registering your bucket and activating it can return the same two codes. No workspace is involved at those steps, so the message is about your organization’s approval, not a workspace’s.

    | What you get | What it means | What to do |
    | ----- | ----- | ----- |
    | A 400 error with `error.details.error_code` set to `grant_required` | Anthropic’s approval doesn’t cover this workspace. The message says the workspace isn’t approved to use External Storage and to contact your Anthropic account team. | Ask your Anthropic account team to have the workspace approved, then send the request again. |
    | A 503 error with `error.details.error_code` set to `authorization_check_unavailable`, and a `Retry-After` header | Anthropic’s approval couldn’t be checked at that moment. | Wait the number of seconds in the `Retry-After` header, then send the same request again. |

    Before you contact your Anthropic account team, check that an Organization Admin has [accepted the EFS and Enterprise Data Controls terms](https://platform.claude.com/docs/en/manage-claude/enterprise-frontier-safeguards/setup-console#get-access). A new approval can take a short while to reach the API, so a request sent right after you get it can still return `grant_required`. Send it again, and contact your Anthropic account team if it keeps happening.

    The attach request can also return `approval_required`. To get Anthropic’s approval to turn off Anthropic Human Review, see [Set up Enterprise Frontier Safeguards on Claude Platform](https://platform.claude.com/docs/en/manage-claude/enterprise-frontier-safeguards/setup-console#get-access).
  </Accordion>

  <Accordion title="The attach request refuses your bucket in transcripts_storage">
    The request returns a 400 error. A failed check changes nothing, so a `safeguards_storage` in the same request isn’t attached either. What to do depends on the error:

    * If `error.details.error_code` is `storage_verification_failed` and `error.details.failed_checks` holds one object whose `check` is `transcripts_support`, <Where bucket="s3" label="Amazon S3">sending the request again doesn’t help. The object’s `message` says why. [Troubleshooting for customer-owned storage](https://platform.claude.com/docs/en/manage-claude/enterprise-frontier-safeguards/external-storage#troubleshooting) says what to do.</Where> <Where bucket="gcs" label="Google Cloud Storage">do what the object’s `message` says, then send the request again.</Where>
    * If `check` is `already_registered`, or the error says that storage can’t be attached for transcripts yet, contact your Anthropic account team.
    * For any other check, fix what its `message` says and send the request again.

    In each case, you can send the same request without `transcripts_storage`. If Anthropic accepts that request, only `safeguards_storage` is attached. If the request without `transcripts_storage` returns `transcripts_storage_required`, use a bucket that can receive Transcripts and Safety Cases, or contact your Anthropic account team.
  </Accordion>

  <Accordion title="Your bucket’s default encryption key changed">
    <Where bucket="s3" label="Amazon S3">

    If your bucket’s default encryption key changed after you activated the bucket and no workspace uses the bucket yet, Anthropic refuses the attach, because it checks the bucket again at that point. To use another key with IAM roles you created with your own tooling, follow these steps:

    1. Delete this External Storage.
    2. Let every role except `media-erasure` use the new key, including where the `transcripts` and `review` roles’ write conditions name the key.
    3. In the new key’s policy, let Amazon S3 call `kms:GenerateDataKey`, as the key policy in your setup file does, so that S3 Inventory can deliver its daily reports.
    4. Set your bucket’s default encryption to the new key, named by its key ARN. The key must meet the requirements for the bucket’s key in the **Your own tooling** tab of [Create your bucket and its KMS key](https://platform.claude.com/docs/en/manage-claude/enterprise-frontier-safeguards/external-storage#create-the-bucket).
    5. Register your bucket again and activate it.

    Anthropic’s CloudFormation template and Terraform file set the roles up for one key and have no supported way to use another. For a setup with fixed role names, such as `anthropic-efs-ingest`, don’t register the same bucket again. Create a new bucket with the file from [Get your setup file](https://platform.claude.com/docs/en/manage-claude/enterprise-frontier-safeguards/external-storage?method=api#get-the-setup-file).

    </Where>

    <Where bucket="gcs" label="Google Cloud Storage">

    The setup file sets your bucket’s default key, so don’t change it. Each time you attach your bucket to a workspace, Anthropic checks that the default key is the one the bucket had when you activated it. If it isn’t, the attach request returns a 400 error with `error.details.error_code` set to `storage_verification_failed` and an `encryption` check in `error.details.failed_checks`.

    To set the key back, apply again from the same folder with the same values. Check that the plan destroys nothing. Then, send the attach request again. Objects written under the other key stay encrypted with it, so keep that key enabled.

    If you can’t set the key back or you want to use another key, contact your Anthropic account team. Do this before you register a new bucket with a new name and apply a new setup file from a new empty folder.

    </Where>
  </Accordion>

  <Accordion title="Only some of a workspace request’s changes were saved">
    If the response says some of the request’s changes might have been saved and others not, read its message. If it says to set `safeguards_storage` (java, php: `safeguardsStorage`; csharp, go: `SafeguardsStorage`) to `none` first, do that. Then, send the same request again. Changes already saved aren’t repeated.

    If a create request returns `workspace_created_incomplete`, don’t send it again. The workspace already exists, and a second create makes a second workspace. Follow the response’s message instead. It usually says to update the workspace that `error.details.workspace_id` names. If your organization has Legacy Zero Data Retention (ZDR) and the message says to update the workspace, archive that workspace and create a new one instead.
  </Accordion>
</AccordionGroup>

</Where>