---
title: Set up customer-owned storage
url: https://platform.claude.com/docs/en/manage-claude/enterprise-frontier-safeguards/external-storage
description: Create a bucket in your own cloud account, connect it in the Claude Console, and confirm that your Sealed Safety Data arrives in it.
---

<Warning>
  Enterprise Frontier Safeguards is in beta. It’s available under your agreement with Anthropic, such as the Internal use only terms, the [Commercial Terms of Service](https://www.anthropic.com/legal/commercial-terms), and the [Service Specific Terms](https://www.anthropic.com/legal/service-specific-terms).
</Warning>

With Enterprise Frontier Safeguards (EFS), [customer-owned storage](https://platform.claude.com/docs/en/manage-claude/enterprise-frontier-safeguards/customer-owned-storage) keeps a workspace’s Sealed Safety Data in a bucket in your own cloud account.

<Where cloud="aws" label="Claude Platform on AWS">

Start with [Set up Enterprise Frontier Safeguards on Claude Platform on AWS](https://platform.claude.com/docs/en/manage-claude/enterprise-frontier-safeguards/setup-claude-platform-on-aws), and use this page for the bucket itself.

</Where>

<Where cloud="gcp" label="Claude Models on Google Cloud (Anthropic managed)">

Start with [Set up Enterprise Frontier Safeguards on Claude Models on Google Cloud (Anthropic managed)](https://platform.claude.com/docs/en/manage-claude/enterprise-frontier-safeguards/setup-claude-models-on-google-cloud-anthropic-managed).

</Where>

<Where bucket="s3" label="Amazon S3">

## Set up customer-owned storage on Amazon S3

<Where method="console" label="Claude Console">

To set up your storage in Amazon S3, create the resources in your own cloud account, then connect them in the Claude Console:

1. [Update your cloud organization’s policies](https://platform.claude.com/docs/en/manage-claude/enterprise-frontier-safeguards/external-storage#if-an-aws-organization-policy-blocks-anthropic) to allow access from select external accounts.
2. [Create your bucket and its encryption key](https://platform.claude.com/docs/en/manage-claude/enterprise-frontier-safeguards/external-storage#create-the-bucket).
3. [Create the roles](https://platform.claude.com/docs/en/manage-claude/enterprise-frontier-safeguards/external-storage#create-the-roles) that give Anthropic access to your bucket.
4. [Connect your bucket in the Claude Console](https://platform.claude.com/docs/en/manage-claude/enterprise-frontier-safeguards/external-storage#connect-the-bucket), and test the setup.

Once the test passes, you can [use your bucket in a workspace](https://platform.claude.com/docs/en/manage-claude/enterprise-frontier-safeguards/external-storage#use-your-bucket-in-a-workspace).

The **Connect storage** dialog gives you the setup file and tests your setup.

</Where>

<Where method="api" label="Admin API">

You can use the Admin API to register, check, and attach your Amazon S3 bucket for [customer-owned storage](https://platform.claude.com/docs/en/manage-claude/enterprise-frontier-safeguards/customer-owned-storage). The Admin API is useful if you want to script your setup or manage many workspaces. Although you can handle most steps through the API, you still need to get a setup file from the Claude Console, as [Get your setup file](https://platform.claude.com/docs/en/manage-claude/enterprise-frontier-safeguards/external-storage#get-the-setup-file) describes.

In the API, an External Storage is Anthropic’s record of your bucket, not your bucket itself.

</Where>

## Before you begin

Make sure that you have the following:

* **An Organization Admin** in the Claude Console, who gets the setup file and connects your bucket.
* **[Access to Enterprise Frontier Safeguards](https://platform.claude.com/docs/en/manage-claude/enterprise-frontier-safeguards/setup-console).** If your organization has it, the [Programs](https://platform.claude.com/settings/programs) page in the Claude Console shows it with a **Configure** button.
* **A cloud account for your bucket.** Anthropic recommends a dedicated account that holds only this bucket and that no other Anthropic organization has used for customer-owned storage. You can also [use an account that holds other buckets](https://platform.claude.com/docs/en/manage-claude/enterprise-frontier-safeguards/external-storage#create-the-bucket-and-roles).
* **No automation that deletes your bucket, its key, or the roles.** Check with the team that manages the cloud account, because some test accounts have a cleanup job. If something deletes one of them, [your bucket stops working](https://platform.claude.com/docs/en/manage-claude/enterprise-frontier-safeguards/external-storage-manage#if-your-bucket-stops-working).

<Warning title="Using a bucket ties it to one Anthropic organization">
  The first time you use a bucket, you tie the bucket, its name, its key, and its roles to this organization. That first use is when you select the bucket for a workspace and save, or create a workspace with it (in the API, the first attach request that succeeds). Treat the tie as permanent. Don’t plan on another Anthropic organization using the bucket, its name, its key, or its roles for customer-owned storage.
</Warning>

<Where method="api" label="Admin API">

### Authenticate your requests

<Tabs>
  <Tab title="cURL">
    Every request on this page sends `anthropic-version: 2026-10-21` and `anthropic-beta: efs-2026-10-01`.

    Use an [access token with the `org:admin` scope](https://platform.claude.com/docs/en/manage-claude/admin-api-keys#get-a-token-with-the-org-admin-scope) for every request on this page. The account that it belongs to must have the admin role.

    The examples read an access token from `$ANTHROPIC_AUTH_TOKEN` and send it in the `authorization: Bearer` header. The token is short-lived: if a request returns a 401 error, get a new one.
  </Tab>

  <Tab title="CLI">
    Use an [access token with the `org:admin` scope](https://platform.claude.com/docs/en/manage-claude/admin-api-keys#get-a-token-with-the-org-admin-scope) for every request on this page. The account that it belongs to must have the admin role.

    Set `ANTHROPIC_AUTH_TOKEN` to the token, and unset `ANTHROPIC_API_KEY`. When both are set, the `ant` CLI sends the API key. The token is short-lived: if a request returns a 401 error, get a new one.

    The CLI sends your credential and the `anthropic-version` header for you. On the External Storage requests, it also sends `anthropic-beta: efs-2026-10-01`. On workspace requests that set `inference_data_privacy`, it doesn’t, so pass `efs-2026-10-01` with `--beta` yourself, as the attach and detach examples show.

    When the API refuses a request, the CLI prints the whole response body. Look there for `error.details.error_code`.
  </Tab>

  <Tab title="Python">
    Use an [access token with the `org:admin` scope](https://platform.claude.com/docs/en/manage-claude/admin-api-keys#get-a-token-with-the-org-admin-scope) for every request on this page. The account that it belongs to must have the admin role.

    Set `ANTHROPIC_AUTH_TOKEN` to the token, and unset `ANTHROPIC_API_KEY`. When both are set, the SDK sends the API key. The token is short-lived: if a request returns a 401 error, get a new one.

    The SDK sends your credential and the `anthropic-version` header for you. On the External Storage requests, it also sends `anthropic-beta: efs-2026-10-01`. On workspace requests that set `inference_data_privacy`, it doesn’t, so pass `efs-2026-10-01` to the SDK yourself, as the attach and detach examples show.

    When the API refuses a request, the SDK call fails with an error whose text holds the whole response body. Look there for `error.details.error_code`.
  </Tab>

  <Tab title="TypeScript">
    Use an [access token with the `org:admin` scope](https://platform.claude.com/docs/en/manage-claude/admin-api-keys#get-a-token-with-the-org-admin-scope) for every request on this page. The account that it belongs to must have the admin role.

    Set `ANTHROPIC_AUTH_TOKEN` to the token, and unset `ANTHROPIC_API_KEY`. When both are set, the SDK sends the API key. The token is short-lived: if a request returns a 401 error, get a new one.

    The SDK sends your credential and the `anthropic-version` header for you. On the External Storage requests, it also sends `anthropic-beta: efs-2026-10-01`. On workspace requests that set `inference_data_privacy`, it doesn’t, so pass `efs-2026-10-01` to the SDK yourself, as the attach and detach examples show.

    When the API refuses a request, the SDK call fails with an error whose text holds the whole response body. Look there for `error.details.error_code`.
  </Tab>

  <Tab title="C#">
    Use an [access token with the `org:admin` scope](https://platform.claude.com/docs/en/manage-claude/admin-api-keys#get-a-token-with-the-org-admin-scope) for every request on this page. The account that it belongs to must have the admin role.

    Set `ANTHROPIC_AUTH_TOKEN` to the token, and unset `ANTHROPIC_API_KEY`. When both are set, the SDK sends the API key. The token is short-lived: if a request returns a 401 error, get a new one.

    The SDK sends your credential and the `anthropic-version` header for you. On the External Storage requests, it also sends `anthropic-beta: efs-2026-10-01`. On workspace requests that set `inference_data_privacy`, it doesn’t, so pass `efs-2026-10-01` to the SDK yourself, as the attach and detach examples show.

    When the API refuses a request, the SDK call fails with an error whose text holds the whole response body. Look there for `error.details.error_code`.
  </Tab>

  <Tab title="Go">
    Use an [access token with the `org:admin` scope](https://platform.claude.com/docs/en/manage-claude/admin-api-keys#get-a-token-with-the-org-admin-scope) for every request on this page. The account that it belongs to must have the admin role.

    Set `ANTHROPIC_AUTH_TOKEN` to the token, and unset `ANTHROPIC_API_KEY`. When both are set, the SDK sends the API key. The token is short-lived: if a request returns a 401 error, get a new one.

    The SDK sends your credential and the `anthropic-version` header for you. On the External Storage requests, it also sends `anthropic-beta: efs-2026-10-01`. On workspace requests that set `inference_data_privacy`, it doesn’t, so pass `efs-2026-10-01` to the SDK yourself, as the attach and detach examples show.

    When the API refuses a request, the SDK call fails with an error whose text holds the whole response body. Look there for `error.details.error_code`.
  </Tab>

  <Tab title="Java">
    Use an [access token with the `org:admin` scope](https://platform.claude.com/docs/en/manage-claude/admin-api-keys#get-a-token-with-the-org-admin-scope) for every request on this page. The account that it belongs to must have the admin role.

    Set `ANTHROPIC_AUTH_TOKEN` to the token, and unset `ANTHROPIC_API_KEY`. When both are set, the SDK sends the API key. The token is short-lived: if a request returns a 401 error, get a new one.

    The SDK sends your credential and the `anthropic-version` header for you. On the External Storage requests, it also sends `anthropic-beta: efs-2026-10-01`. On workspace requests that set `inference_data_privacy`, it doesn’t, so pass `efs-2026-10-01` to the SDK yourself, as the attach and detach examples show.

    When the API refuses a request, the SDK call fails with an error whose text holds the whole response body. Look there for `error.details.error_code`.
  </Tab>

  <Tab title="PHP">
    Use an [access token with the `org:admin` scope](https://platform.claude.com/docs/en/manage-claude/admin-api-keys#get-a-token-with-the-org-admin-scope) for every request on this page. The account that it belongs to must have the admin role.

    Set `ANTHROPIC_AUTH_TOKEN` to the token, and unset `ANTHROPIC_API_KEY`. When both are set, the SDK sends the API key. The token is short-lived: if a request returns a 401 error, get a new one.

    The SDK sends your credential and the `anthropic-version` header for you. On the External Storage requests, it also sends `anthropic-beta: efs-2026-10-01`. On workspace requests that set `inference_data_privacy`, it doesn’t, so pass `efs-2026-10-01` to the SDK yourself, as the attach and detach examples show.

    When the API refuses a request, the SDK call fails with an error whose text holds the whole response body. Look there for `error.details.error_code`.
  </Tab>

  <Tab title="Ruby">
    Use an [access token with the `org:admin` scope](https://platform.claude.com/docs/en/manage-claude/admin-api-keys#get-a-token-with-the-org-admin-scope) for every request on this page. The account that it belongs to must have the admin role.

    Set `ANTHROPIC_AUTH_TOKEN` to the token, and unset `ANTHROPIC_API_KEY`. When both are set, the SDK sends the API key. The token is short-lived: if a request returns a 401 error, get a new one.

    The SDK sends your credential and the `anthropic-version` header for you. On the External Storage requests, it also sends `anthropic-beta: efs-2026-10-01`. On workspace requests that set `inference_data_privacy`, it doesn’t, so pass `efs-2026-10-01` to the SDK yourself, as the attach and detach examples show.

    When the API refuses a request, the SDK call fails with an error whose text holds the whole response body. Look there for `error.details.error_code`.
  </Tab>

  <Tab title="Rust">
    Turn on the SDK’s Admin API methods with `cargo add anthropic --features admin`.

    Use an [access token with the `org:admin` scope](https://platform.claude.com/docs/en/manage-claude/admin-api-keys#get-a-token-with-the-org-admin-scope) for every request on this page. The account that it belongs to must have the admin role.

    Set `ANTHROPIC_AUTH_TOKEN` to the token, and unset `ANTHROPIC_API_KEY`. When both are set, the SDK sends the API key. The token is short-lived: if a request returns a 401 error, get a new one.

    The SDK sends your credential and the `anthropic-version` header for you. On the External Storage requests, it also sends `anthropic-beta: efs-2026-10-01`. On workspace requests that set `inference_data_privacy`, it doesn’t, so pass `efs-2026-10-01` to the SDK yourself, as the attach and detach examples show.

    When the API refuses a request, the SDK call fails with an error whose text holds the whole response body. Look there for `error.details.error_code`.

    In Rust, the error’s text doesn’t hold the body, so call `error_code()` on the API error instead. [Catch errors by kind](https://platform.claude.com/docs/en/api/handle-errors#catch-errors-by-kind) shows how.
  </Tab>
</Tabs>

## Register your bucket

You can register your bucket before you create it. The Claude Console uses the details that you register to fill in [your setup file](https://platform.claude.com/docs/en/manage-claude/enterprise-frontier-safeguards/external-storage#get-the-setup-file).

Tell Anthropic which bucket you plan to use:

<CodeGroup>
  ```bash cURL
  curl https://api.anthropic.com/v1/organizations/external_storage \
    -H "authorization: Bearer $ANTHROPIC_AUTH_TOKEN" \
    -H "anthropic-version: 2026-10-21" \
    -H "anthropic-beta: efs-2026-10-01" \
    -H "content-type: application/json" \
    -d '{
      "display_name": "Claude retention",
      "provider_config": {
        "type": "aws",
        "account_id": "111122223333",
        "bucket_name": "acme-claude-retention",
        "region": "us-east-1"
      }
    }'
  ```

  ```bash CLI
  ant beta:organization:external-storage create \
    --display-name "Claude retention" \
    --provider-config '{type: aws, account_id: "111122223333", bucket_name: acme-claude-retention, region: us-east-1}'
  ```

  ```python Python
  client = anthropic.Anthropic()

  storage = client.beta.organization.external_storage.create(
      display_name="Claude retention",
      provider_config={
          "type": "aws",
          "account_id": "111122223333",
          "bucket_name": "acme-claude-retention",
          "region": "us-east-1",
      },
  )

  print(f"id: {storage.id}")
  print(f"status: {storage.status.type}")
  ```

  ```typescript TypeScript
  const client = new Anthropic();

  const storage = await client.beta.organization.externalStorage.create({
    display_name: "Claude retention",
    provider_config: {
      type: "aws",
      account_id: "111122223333",
      bucket_name: "acme-claude-retention",
      region: "us-east-1"
    }
  });

  console.log(`id: ${storage.id}`);
  console.log(`status: ${storage.status.type}`);
  ```

  ```csharp C#
  using Anthropic.Models.Beta.Organization.ExternalStorage;

  AnthropicClient client = new();

  var storage = await client.Beta.Organization.ExternalStorage.Create(new()
  {
      DisplayName = "Claude retention",
      ProviderConfig = new BetaAwsExternalStorageConfigParam
      {
          AccountID = "111122223333",
          BucketName = "acme-claude-retention",
          Region = "us-east-1",
      },
  });

  Console.WriteLine($"id: {storage.ID}");
  Console.WriteLine($"status: {storage.Status.Type.Raw()}");
  ```

  ```go Go
  client := anthropic.NewClient()

  storage, err := client.Beta.Organization.ExternalStorage.New(
  	context.Background(),
  	anthropic.BetaOrganizationExternalStorageNewParams{
  		DisplayName: anthropic.String("Claude retention"),
  		ProviderConfig: anthropic.BetaOrganizationExternalStorageNewParamsProviderConfigUnion{
  			OfAWS: &anthropic.BetaAWSExternalStorageConfigParam{
  				AccountID:  "111122223333",
  				BucketName: "acme-claude-retention",
  				Region:     "us-east-1",
  			},
  		},
  	},
  )
  if err != nil {
  	log.Fatal(err)
  }

  fmt.Printf("id: %s\n", storage.ID)
  fmt.Printf("status: %s\n", storage.Status.Type)
  ```

  ```java Java
  import com.anthropic.models.beta.organization.externalstorage.BetaAwsExternalStorageConfigParam;
  import com.anthropic.models.beta.organization.externalstorage.ExternalStorageCreateParams;

  void main() {
      AnthropicClient client = AnthropicOkHttpClient.fromEnv();

      var params = ExternalStorageCreateParams.builder()
          .displayName("Claude retention")
          .providerConfig(BetaAwsExternalStorageConfigParam.builder()
              .accountId("111122223333")
              .bucketName("acme-claude-retention")
              .region("us-east-1")
              .build())
          .build();
      var storage = client.beta().organization().externalStorage().create(params);

      IO.println("id: " + storage.id());
      IO.println("status: " + storage.status().type());
  }
  ```

  ```php PHP
  $client = new Client();

  $storage = $client->beta->organization->externalStorage->create(
      displayName: 'Claude retention',
      providerConfig: [
          'type' => 'aws',
          'accountID' => '111122223333',
          'bucketName' => 'acme-claude-retention',
          'region' => 'us-east-1',
      ],
  );

  echo "id: {$storage->id}\n";
  echo "status: {$storage->status->type}\n";
  ```

  ```ruby Ruby
  client = Anthropic::Client.new

  storage = client.beta.organization.external_storage.create(
    display_name: "Claude retention",
    provider_config: {
      type: :aws,
      account_id: "111122223333",
      bucket_name: "acme-claude-retention",
      region: "us-east-1"
    }
  )

  puts "id: #{storage.id}"
  puts "status: #{storage.status.type}"
  ```

  ```rust Rust
  use anthropic::{
      Client,
      types::beta::organization::external_storage::{
          BetaAwsExternalStorageConfigParam, ExternalStorageCreateParams,
      },
  };

  #[tokio::main]
  async fn main() -> anthropic::Result<()> {
      let client = Client::from_env()?;

      let config = BetaAwsExternalStorageConfigParam::builder()
          .account_id("111122223333")
          .bucket_name("acme-claude-retention")
          .region("us-east-1")
          .build();
      let params = ExternalStorageCreateParams::new(config).display_name("Claude retention");
      let external_storage = client.beta().organization().external_storage();
      let storage = external_storage.create(params).await?;

      println!("id: {}", storage.id);
      println!("status: {}", storage.status.kind());
      Ok(())
  }
  ```
</CodeGroup>

`provider_config` identifies your bucket. Before you send the request, check each field against its constraint:

* `type`: `aws`.
* `account_id`: the 12-digit ID of the AWS account that owns your bucket. [Create and connect your bucket](https://platform.claude.com/docs/en/manage-claude/enterprise-frontier-safeguards/external-storage#create-the-bucket-and-roles) outlines when an account can hold more than one bucket.
* `bucket_name`: globally unique, 3 to 63 lowercase letters, digits, and hyphens, starting and ending with a letter or digit, with no dots. If the setup file creates your bucket, don’t reuse the name of a bucket that you already own.
* `region`: the AWS region your bucket is in, one of the [regions that Anthropic supports](https://platform.claude.com/docs/en/manage-claude/enterprise-frontier-safeguards/external-storage#create-the-bucket). If your bucket isn’t in the region you give, [activating your bucket](https://platform.claude.com/docs/en/manage-claude/enterprise-frontier-safeguards/external-storage#api-activate) fails.

The response looks like this:

```json
{
  "type": "external_storage",
  "id": "estrg_01SDCCSbTxrXDpWc1phhtcfK",
  "display_name": "Claude retention",
  "provider_config": {
    "type": "aws",
    "account_id": "111122223333",
    "bucket_name": "acme-claude-retention",
    "region": "us-east-1"
  },
  "status": {
    "type": "pending_configuration"
  },
  "setup_template_version": null,
  "created_at": "2026-10-08T17:00:00Z",
  "updated_at": "2026-10-08T17:00:00Z"
}
```

Keep your bucket’s `id`, which starts with `estrg_`, for use in later steps.

The request can fail for reasons such as these:

* **Your organization isn’t approved:** If your organization can make these requests but Anthropic hasn’t approved it to use customer-owned storage, the response tells you to contact your Anthropic account team.
* **Your organization isn’t eligible:** If `error.details.error_code` is `organization_not_eligible`, customer-owned storage isn’t available to your organization.
* **The bucket is already registered:** Anthropic refuses a second registration of the same bucket. To find the existing one, list your External Storage with `GET /v1/organizations/external_storage`.

</Where>

## Create and connect your bucket

To set up customer-owned storage, you need to create three things in your AWS account: your bucket, a KMS key, and IAM roles. With CloudFormation or Terraform, one file creates all of them. With your own tooling, you create each one yourself.

You can put more than one bucket in the same AWS account, even if the buckets belong to different Anthropic organizations. If you do, or if other teams work in the account, keep the following in mind:

* **Separate resources:** Each organization needs a bucket and a KMS key of its own, and each bucket needs a stack of its own or, with Terraform, a folder of its own.
* **Who else works in the account:** Anyone in the AWS account who can create IAM roles, or who has wide Amazon S3 and AWS KMS permissions, can read your Transcripts and Safety Case files, delete files, and cut off Anthropic’s access.

### 1. Update your AWS organization’s policies

In this step, you add an exception for Anthropic’s AWS account to your AWS organization’s policies, so that Anthropic can reach your bucket. You need this step only if your AWS organization has a resource control policy (RCP) that denies AWS STS actions to principals outside the organization. If you skip the change under a policy like that, **Test setup** fails at the IAM roles. Another team often makes the change, so it makes sense to ask for it early.

Anthropic reaches your bucket through IAM roles that you create in a later step. It assumes those roles from its AWS account, `804820989669`, and works in Amazon S3 and AWS KMS as those roles. Under an RCP of that kind, AWS refuses Anthropic’s requests to assume the roles, whatever the roles’ trust policies say.

#### Find out whether the step applies

If you created your AWS account with **Sign up for AWS (new)**, the step applies. That account belongs to an AWS organization whose policies AWS manages, and those policies include an RCP of this kind. The policy is `ManagedAccountResourceControlPolicy`, and the statement is `DenyAnyoneOutsideMyOrgAndAWS`. Before you try to change the policy, read [Managed policies for your organization](https://docs.aws.amazon.com/accounts/latest/reference/scps-and-rcps-for-projects.html) in AWS’s documentation.

For any other account, ask the team that manages your AWS organization’s policies whether an RCP denies AWS STS actions to principals outside the organization. If none does, skip this change and go to [step 2](https://platform.claude.com/docs/en/manage-claude/enterprise-frontier-safeguards/external-storage#create-the-bucket).

#### Add Anthropic’s AWS account to the policy

Ask the team that manages your AWS organization’s policies to add Anthropic’s AWS account to the statement that denies outside principals. In this example, the added line is `aws:PrincipalAccount`, beside the organization ID:

```json
{
  "Sid": "EnforceOrgIdentities",
  "Effect": "Deny",
  "Principal": "*",
  "Action": ["sts:*", "s3:*", "kms:*"],
  "Resource": "*",
  "Condition": {
    "StringNotEqualsIfExists": {
      "aws:PrincipalOrgID": "o-exampleorgid",
      "aws:PrincipalAccount": "804820989669"
    },
    "BoolIfExists": { "aws:PrincipalIsAWSService": "false" }
  }
}
```

If your own statement already lists accounts under `aws:PrincipalAccount`, add `804820989669` to that list instead of adding a second line.

If a workspace on Claude Platform also uses a [customer-managed encryption key](https://platform.claude.com/docs/en/manage-claude/enterprise-frontier-safeguards/customer-managed-keys) in AWS KMS, Anthropic calls that key from account `915198916910`. If your statement denies AWS KMS actions, add that account too.

The added line in the example exempts every principal in Anthropic’s AWS account, for every action and every resource that the statement covers. A narrower exception should be enough, but Anthropic has seen **Test setup** pass only with the account-wide exception. For what a narrower exception has to allow, see [Template reference](https://platform.claude.com/docs/en/manage-claude/enterprise-frontier-safeguards/external-storage#template-reference).

<Where method="console" label="Claude Console">

#### Check that it worked

To check the change, run **Test setup** in step 4. If a policy blocks Anthropic, the test shows [several failed checks](https://platform.claude.com/docs/en/manage-claude/enterprise-frontier-safeguards/external-storage#troubleshooting).

</Where>

### 2. Create your bucket and its KMS key

In this step, you create the bucket that holds your data, along with its KMS key. Don’t use the same bucket for [Enterprise Frontier Safeguards on Amazon Bedrock](https://platform.claude.com/docs/en/manage-claude/enterprise-frontier-safeguards/setup-amazon-bedrock). The KMS key is the bucket’s default encryption key, so it encrypts what Anthropic writes there. This key is separate from the [customer-managed key](https://platform.claude.com/docs/en/manage-claude/enterprise-frontier-safeguards/customer-managed-keys#attach-a-customer-managed-key) you attach to a workspace.

Create your bucket and its KMS key in one of these AWS regions:

* `us-east-1` (recommended)
* `us-east-2`
* `us-west-2`
* `eu-central-1`
* `eu-west-1`
* `ap-northeast-1`
* `ap-southeast-2`

You can’t change a bucket’s region later. Your bucket’s region determines where your cloud provider stores the bucket’s objects. It doesn’t change [where model inference runs](https://platform.claude.com/docs/en/manage-claude/data-residency#inference-geo) or where Anthropic processes your data.

The setup file creates the key and the bucket with these settings:

| Resource | Settings |
| ----- | ----- |
| KMS key | A single-region key in the same AWS account and region as the bucket, with rotation on. Your account administers it. Its policy names neither Anthropic nor the roles. |
| Bucket | Versioning on. Default encryption with the KMS key, named by its key ARN, with S3 Bucket Key on. Public access blocked. ACLs off (`BucketOwnerEnforced`). S3 Object Lock off. |
| Lifecycle rules | The next table lists what they do. |
| S3 Inventory | Daily reports for `slab/` and `media/`. Amazon S3 delivers them under `inventory/` in the same bucket. Two more reports cover the same prefixes under `safeguards-data/` and go under `safeguards-data/inventory/`. |
| Bucket policy | It denies permanent deletes of object versions under `slab/`, refuses requests without TLS, and lets Amazon S3 deliver the inventory reports. It also refuses every IAM role whose name starts with `anthropic-efs-`, except this setup’s. |

Keep `anthropic-efs-` out of your own roles’ names and paths, including the role that deploys the file, because the bucket policy refuses those roles.

The lifecycle rules do the following:

| What the lifecycle rules act on | What they do |
| ----- | ----- |
| Old versions under `slab/` and `media/` | Delete them after 3 days |
| Incomplete multipart uploads | Stop them after 7 days |
| Inventory reports | Expire them after 14 days |
| Leftover delete markers | Remove them |
| Transcripts and Safety Case summaries | Expire them after 28 days, and delete their earlier versions 3 days later |
| Other Safety Case files, your team’s responses included | Expire them after 2,555 days (about 7 years), and keep each earlier version for the same number of days after it stops being current |

#### Get your setup file

<Where method="console" label="Claude Console">

Get the setup file and its commands from the **Create in AWS** step of the **Connect storage** dialog. If the dialog isn’t open, open it as [step 4](https://platform.claude.com/docs/en/manage-claude/enterprise-frontier-safeguards/external-storage#connect-the-bucket) describes, enter your bucket’s details, and stop at **Create in AWS**. Save the file and commands, because the Claude Console doesn’t show them after the test passes. If someone else runs the file in AWS, send them the file and commands, and click **Test setup** when they’ve finished.

</Where>

<Where method="api" label="Admin API">

Get the setup file and its commands from the Claude Console, which fills in your values. As an Organization Admin, open the [Data retention](https://platform.claude.com/data-controls/retention) page and select **Organization** at the top. Click **Finish setup** beside the bucket you registered, and stop at **Create in AWS**. Run the file as [Create your bucket and its KMS key](https://platform.claude.com/docs/en/manage-claude/enterprise-frontier-safeguards/external-storage#create-the-bucket) describes. You can also create the same resources another way, as long as they match the file.

</Where>

Create everything in the region that you entered in the dialog, even if the file’s header names another region. For a new bucket, run only the file that the dialog gives you, which creates seven roles. If you already ran an earlier file that creates roles with fixed names, see “Test setup says that Anthropic could not assume the verify role” in [Troubleshooting for customer-owned storage](https://platform.claude.com/docs/en/manage-claude/enterprise-frontier-safeguards/external-storage#troubleshooting).

<Warning title="Don’t run a seven-role file over a setup with fixed role names">
  If you have a setup that passed **Test setup** and its roles have fixed names, such as `anthropic-efs-ingest`, leave that setup and its storage destination as they are. In that setup’s Terraform folder, don’t apply a file that creates seven roles, because the apply deletes the fixed-name roles and cuts off Anthropic’s access.
</Warning>

<Tabs>
  <Tab title="CloudFormation">
    #### Deploy the CloudFormation stack

    1. **Check the AWS account.** Save the file in an empty folder. From that folder, run `aws sts get-caller-identity` and check that it shows the AWS account for your bucket.
    2. **Deploy the stack.** In the same terminal, run the dialog’s deploy command as shown, which has your values filled in. Don’t change the stack’s name, `anthropic-storage-<RoleDigest>`, because the template refuses any other. `RoleDigest` is a 20-character value that’s already in the command.

    **Check that it worked.** The command prints `Successfully created/updated stack` and your stack’s name. If the deploy fails, see [Troubleshooting](https://platform.claude.com/docs/en/manage-claude/enterprise-frontier-safeguards/external-storage#troubleshooting).
  </Tab>

  <Tab title="Terraform">
    #### Apply the Terraform file

    The Terraform file needs Terraform 1.5 or later and version 5 or 6 of the AWS provider.

    1. **Check the AWS account.** Save the file in an empty folder, because Terraform loads every `.tf` file in the folder. Run `aws sts get-caller-identity` and check that it shows the AWS account for your bucket.
    2. **Apply the file.** From that folder, run the dialog’s commands, which have your values filled in. Don’t edit the file. Read the plan before you type `yes`, on this apply and every later one, and stop if the first plan shows anything to destroy.

    **Check that it worked.** The apply ends with `Apply complete!` and lists its outputs, including the bucket’s name, its region, and the key’s ARN. If the apply fails, see [Troubleshooting](https://platform.claude.com/docs/en/manage-claude/enterprise-frontier-safeguards/external-storage#troubleshooting).

    Keep the whole folder, including `terraform.tfstate`, `.terraform/`, and `.terraform.lock.hcl`. The file has no backend block, so Terraform keeps its state there. If you lose that state, the next apply fails at the bucket until you restore the state or run `terraform import` for the resources.
  </Tab>

  <Tab title="Your own tooling">
    #### Create the key and the bucket yourself

    With your own tooling, you build from the CloudFormation template. [Open the **Create in AWS** step](https://platform.claude.com/docs/en/manage-claude/enterprise-frontier-safeguards/external-storage#get-the-setup-file) of the **Connect storage** dialog, select **CloudFormation** to download the template, then select **Your own tooling** and note the external ID and the role ARNs. Copy every setting from that template, because **Test setup** checks parts of your setup against it. Replace the template’s `${…}` placeholders with your own values. For the partition, use `aws`.

    **Create the key:**

    * Create a single-region KMS key in your bucket’s AWS account, in the region where you create the bucket. Match the template’s key, which is symmetric and has rotation on.
    * Copy the template’s key policy, which lets your account administer the key. It also lets Amazon S3 call `kms:GenerateDataKey` for this account and this bucket, so that S3 Inventory can deliver its daily reports.

    **Create the bucket** with the settings in this step’s table. Copy the template’s lifecycle rules, S3 Inventory configurations, and bucket policy, and add no other lifecycle rule.

    In the bucket’s default encryption, name the key by its key ARN. **Test setup** fails if you name the key by an alias name, an alias ARN, or a bare key ID. It also fails if your bucket lacks one of the template’s required lifecycle rules, or has another rule that expires objects.

    **Test setup** doesn’t check the following parts of your setup, so compare them with the template yourself:

    * The rest of the bucket policy. **Test setup** checks only the two statements that refuse other setups’ roles.
    * The S3 Inventory configurations.
    * The KMS key’s policy and its settings, such as rotation. **Test setup** only confirms that Anthropic can use the key through Amazon S3.
  </Tab>
</Tabs>

### 3. Create the IAM roles

This step covers the seven IAM roles that give Anthropic access to your bucket. Each role allows one kind of work. Each role’s name is `anthropic-efs-<RoleDigest>-<ending>`, where `RoleDigest` is a 20-character value that’s specific to this setup.

| Role name ends in | What Anthropic does through it | What it can do with your bucket’s KMS key |
| ----- | ----- | ----- |
| `ingest` | Writes your Sealed Safety Data under `slab/` and `media/`. | `kms:GenerateDataKey` and `kms:Decrypt` |
| `read` | Reads under `slab/`, `media/`, and `slab-manifest/`, and lists those three prefixes. | `kms:Decrypt` |
| `maintenance` | Reads and writes objects under `slab/`, `media/`, and `slab-manifest/`, and adds delete markers to them. Reads the inventory reports under `inventory/` and the bucket’s configuration. Lists `slab/`, `media/`, `slab-manifest/`, and `inventory/`. Can list unfinished multipart uploads anywhere in the bucket. It never removes an object version. | `kms:GenerateDataKey` and `kms:Decrypt` |
| `media-erasure` | Lists `media/` and permanently deletes object versions under it, and nothing else. | Nothing |
| `verify` | Writes, reads, and deletes test objects and their versions under `verify/`, and lists object versions there. Reads the bucket’s configuration. Can read the inventory report manifests under `inventory/`, and list `inventory/`. | `kms:GenerateDataKey`, `kms:Decrypt`, and `kms:DescribeKey` |
| `transcripts` | Writes Transcripts under `transcripts/`. Can list and permanently delete their versions. It can’t read a Transcript. | `kms:GenerateDataKey` and `kms:Decrypt` |
| `review` | Writes, reads, and lists Safety Cases under `review-cases/`. Writes summaries and Safety Notices under `review-summaries/` and `review-notices/`. Reads and lists your team’s responses under `review-responses/`. Can permanently delete cases, summaries, and Safety Notices. It can’t read a Transcript, or write, change, or delete a response. | `kms:GenerateDataKey` and `kms:Decrypt` |

Each role trusts only roles in Anthropic’s AWS account, `804820989669`, whose names start with `anthropic-storage-broker-` (for the review role, `anthropic-review-broker-`). The caller must be in Anthropic’s AWS organization. Each role also requires your external ID and a source identity from that role’s permitted set. Your setup file has each role’s full policy.

For each of the first five roles in the table, the permissions also apply to the same prefixes under `safeguards-data/`, such as `safeguards-data/slab/`. The lifecycle rules and the bucket policy cover those prefixes too. [What protects object versions in your bucket](https://platform.claude.com/docs/en/manage-claude/enterprise-frontier-safeguards/external-storage-manage#what-protects-object-versions) says what Anthropic’s roles can’t delete.

<Tabs>
  <Tab title="CloudFormation">
    #### Use the roles from the CloudFormation stack

    The stack you deployed in [step 2](https://platform.claude.com/docs/en/manage-claude/enterprise-frontier-safeguards/external-storage#create-the-bucket) created all the roles, so there’s nothing to run here.
  </Tab>

  <Tab title="Terraform">
    #### Use the roles from the Terraform apply

    The apply in [step 2](https://platform.claude.com/docs/en/manage-claude/enterprise-frontier-safeguards/external-storage#create-the-bucket) created all the roles, so there’s nothing to run here.
  </Tab>

  <Tab title="Your own tooling">
    #### Create the roles yourself

    The **Your own tooling** option in the **Create in AWS** step lists role ARNs. Create one role for each ARN, with the exact name that the ARN contains.

    Copy each role’s whole trust policy and its permissions from your CloudFormation template. The `transcripts` and `review` roles’ permissions are in `TranscriptsRolePolicy` and `ReviewRolePolicy`. Then, adjust each copy:

    * **Trust policy:** Set the external ID to the value that **Your own tooling** shows, and change nothing else.
    * **Permissions:** Replace the template’s references with your own values, including your region and your KMS key’s ARN.

    For every role, compare the permissions and the trust policy with the template yourself. **Test setup** doesn’t read any role’s permissions or trust policy.
  </Tab>
</Tabs>

<Warning title="Leave the bucket and the roles as they are">
  After you create your bucket and the roles, don’t change the bucket, its bucket policy, its KMS key’s policy, or the roles. The one change that you can make is to set [`ReviewExpiryDays`](https://platform.claude.com/docs/en/manage-claude/enterprise-frontier-safeguards/external-storage#template-reference). If Anthropic’s checks find any other change, they fail.
</Warning>

<Where method="console" label="Claude Console">

### 4. Connect your bucket in the Claude Console

Sign in to the Claude Console in the Anthropic organization whose workspaces will use your bucket, because the roles accept only that organization’s ID.

On the [Data retention](https://platform.claude.com/data-controls/retention) page, select **Organization** at the top. Under **Storage destinations**, click **Connect storage**, or click **Finish setup** if you already started the dialog. A storage destination is the Claude Console’s record of your bucket.

#### Select your provider

Select **Amazon S3**, then click **Continue**.

#### Enter your bucket details

Enter the AWS account ID and AWS region where you’ll create your bucket. Under **New bucket name**, enter the name you’ll give your new bucket. Don’t reuse the name of a bucket that you already own.

#### Create in AWS

If you’ve already run this step’s file, go to **Test setup**. If you haven’t, select **CloudFormation**, **Terraform**, or **Your own tooling**, then follow [steps 1 to 3](https://platform.claude.com/docs/en/manage-claude/enterprise-frontier-safeguards/external-storage#if-an-aws-organization-policy-blocks-anthropic).

#### Test the setup

Click **Test setup**. Anthropic checks your bucket, its key, and the roles for Sealed Safety Data, and lists anything to fix. If the test fails, see [Troubleshooting](https://platform.claude.com/docs/en/manage-claude/enterprise-frontier-safeguards/external-storage#troubleshooting).

</Where>

<Where method="api" label="Admin API">

### 4. Activate your bucket

Ask Anthropic to check your setup. The request has no body:

<CodeGroup>
  ```bash cURL
  curl -X POST https://api.anthropic.com/v1/organizations/external_storage/estrg_01SDCCSbTxrXDpWc1phhtcfK/activate \
    -H "authorization: Bearer $ANTHROPIC_AUTH_TOKEN" \
    -H "anthropic-version: 2026-10-21" \
    -H "anthropic-beta: efs-2026-10-01"
  ```

  ```bash CLI
  ant beta:organization:external-storage activate \
    --external-storage-id estrg_01SDCCSbTxrXDpWc1phhtcfK
  ```

  ```python Python
  client = anthropic.Anthropic()

  storage = client.beta.organization.external_storage.activate(
      "estrg_01SDCCSbTxrXDpWc1phhtcfK"
  )

  print(f"status: {storage.status.type}")
  ```

  ```typescript TypeScript
  const client = new Anthropic();

  const storage = await client.beta.organization.externalStorage.activate(
    "estrg_01SDCCSbTxrXDpWc1phhtcfK"
  );

  console.log(`status: ${storage.status.type}`);
  ```

  ```csharp C#
  AnthropicClient client = new();

  var storage = await client.Beta.Organization.ExternalStorage.Activate(
      "estrg_01SDCCSbTxrXDpWc1phhtcfK"
  );

  Console.WriteLine($"status: {storage.Status.Type.Raw()}");
  ```

  ```go Go
  client := anthropic.NewClient()

  storage, err := client.Beta.Organization.ExternalStorage.Activate(
  	context.Background(),
  	"estrg_01SDCCSbTxrXDpWc1phhtcfK",
  	anthropic.BetaOrganizationExternalStorageActivateParams{},
  )
  if err != nil {
  	log.Fatal(err)
  }

  fmt.Printf("status: %s\n", storage.Status.Type)
  ```

  ```java Java
  AnthropicClient client = AnthropicOkHttpClient.fromEnv();

  var storage = client.beta().organization().externalStorage()
      .activate("estrg_01SDCCSbTxrXDpWc1phhtcfK");

  IO.println("status: " + storage.status().type());
  ```

  ```php PHP
  $client = new Client();

  $storage = $client->beta->organization->externalStorage->activate(
      externalStorageID: 'estrg_01SDCCSbTxrXDpWc1phhtcfK',
  );

  echo "status: {$storage->status->type}\n";
  ```

  ```ruby Ruby
  client = Anthropic::Client.new

  storage = client.beta.organization.external_storage.activate("estrg_01SDCCSbTxrXDpWc1phhtcfK")

  puts "status: #{storage.status.type}"
  ```

  ```rust Rust
  let client = Client::from_env()?;

  let external_storage = client.beta().organization().external_storage();
  let storage = external_storage
      .activate("estrg_01SDCCSbTxrXDpWc1phhtcfK")
      .await?;

  println!("status: {}", storage.status.kind());
  ```
</CodeGroup>

Anthropic checks your bucket, its KMS key, and the roles for Sealed Safety Data while the request runs. If everything passes, the status becomes `available` and your bucket is ready to attach. If a check fails, see [Troubleshooting on Manage customer-owned storage](https://platform.claude.com/docs/en/manage-claude/enterprise-frontier-safeguards/external-storage-manage#api-troubleshooting).

If Anthropic refuses your bucket’s AWS account ID, bucket name, or region, the request returns a 400 error with no `error.details.error_code`. Its `message` says what to do.

</Where>

## Use your storage destination in a workspace

<Where method="console" label="Claude Console">

Once your bucket passes its test, select it for each workspace that should use it. Do this before the workspace carries traffic that you need stored in your bucket, because [the change doesn’t take effect right away](https://platform.claude.com/docs/en/manage-claude/enterprise-frontier-safeguards/external-storage#how-long-changes-take). <Where cloud="aws" label="Claude Platform on AWS">If your organization has a Legacy Zero Data Retention (ZDR) arrangement, use a new workspace, and select the **Enterprise Frontier Safeguards** card and your bucket as you create it. Follow the Legacy ZDR steps in [Set up Enterprise Frontier Safeguards on Claude Platform on AWS](https://platform.claude.com/docs/en/manage-claude/enterprise-frontier-safeguards/setup-claude-platform-on-aws#before-you-begin).</Where>

</Where>

Anthropic strongly recommends a customer-managed key for a workspace that uses customer-owned storage, but doesn’t require one. Before you decide, read [what a customer-managed key adds](https://platform.claude.com/docs/en/manage-claude/enterprise-frontier-safeguards/customer-managed-keys#if-you-use-your-own-bucket) beyond your bucket’s own KMS key.

<Where method="console" label="Claude Console">

<Warning>
  Selecting a bucket for a workspace [ties the bucket to this organization](https://platform.claude.com/docs/en/manage-claude/enterprise-frontier-safeguards/external-storage#before-you-begin). Treat the tie as permanent. Before you select a bucket, check that you’re in the Anthropic organization whose workspaces will use this bucket.
</Warning>

On the workspace’s [Data retention](https://platform.claude.com/data-controls/retention) page, select the **Enterprise Frontier Safeguards** card, then select your bucket under **Sealed Safety Data storage**. <Where cloud="aws" label="Claude Platform on AWS">Also select your bucket under **Safety Case and Transcript storage**.</Where> <Where cloud="claude" label="Claude Platform">**Safety Case and Transcript storage** is optional. Without a bucket under it, your team gets Safety Cases only if your organization has [access to the Safety Cases API](https://platform.claude.com/docs/en/manage-claude/enterprise-frontier-safeguards/safety-cases-api#get-access). You can select your bucket under it if your bucket [can receive Transcripts and Safety Cases](https://platform.claude.com/docs/en/manage-claude/enterprise-frontier-safeguards/external-storage#case-and-transcript-bucket).</Where>

Then, save the workspace. If Anthropic refuses your bucket when you save, see [Troubleshooting](https://platform.claude.com/docs/en/manage-claude/enterprise-frontier-safeguards/external-storage#troubleshooting).

Saving turns Anthropic Human Review off, which [can take up to 2 hours](https://platform.claude.com/docs/en/manage-claude/enterprise-frontier-safeguards/external-storage#how-long-changes-take). To check that your save worked, make sure that **Case review by** reads **My organization** in the workspace’s side panel on the [Workspaces](https://platform.claude.com/settings/workspaces) page. If **Case review by** doesn’t read **My organization**, open the workspace on the [Data retention](https://platform.claude.com/data-controls/retention) page and click **Save** again, even if you’ve changed nothing. If you can’t, or **Case review by** still doesn’t read **My organization**, contact your Anthropic account team before you send real traffic.

</Where>

<Where method="api" label="Admin API">

### Attach your bucket to a workspace

Attach your bucket to each workspace that should use it. Attaching tells Anthropic to store that workspace’s Sealed Safety Data in your bucket.

If the workspace is on [Legacy Zero Data Retention (ZDR)](https://platform.claude.com/docs/en/manage-claude/enterprise-frontier-safeguards/faq#glossary), attaching your bucket moves the workspace to EFS. If the request fails and its `message` says the workspace can’t move to your own storage, [create a workspace with your bucket already attached](https://platform.claude.com/docs/en/manage-claude/enterprise-frontier-safeguards/external-storage#api-create-workspace-attached) instead.

<Warning>
  Before you send this request, check that your key or token belongs to the organization whose workspaces will use this bucket. The first attach request that succeeds [ties your bucket](https://platform.claude.com/docs/en/manage-claude/enterprise-frontier-safeguards/external-storage#before-you-begin), its name, its KMS key, and its IAM roles to that organization. Treat this as permanent.
</Warning>

To attach your bucket, update the workspace with `POST /v1/organizations/workspaces/{workspace_id}` and set `inference_data_privacy.safeguards_storage` to type `external` with your bucket’s ID. This field is the Claude Console’s **Sealed Safety Data storage**.

<CodeGroup>
  ```bash cURL
  curl https://api.anthropic.com/v1/organizations/workspaces/wrkspc_01JwQvzr7rXLA5AGx3HKfFUJ \
    -H "authorization: Bearer $ANTHROPIC_AUTH_TOKEN" \
    -H "anthropic-version: 2026-10-21" \
    -H "anthropic-beta: efs-2026-10-01" \
    -H "content-type: application/json" \
    -d '{
      "inference_data_privacy": {
        "safeguards_storage": {
          "type": "external",
          "external_storage_id": "estrg_01SDCCSbTxrXDpWc1phhtcfK"
        },
        "human_review": {
          "type": "disabled"
        }
      }
    }'
  ```

  ```bash CLI
  ant beta:organization:workspaces update \
    --workspace-id wrkspc_01JwQvzr7rXLA5AGx3HKfFUJ \
    --beta efs-2026-10-01 <<YAML
  inference_data_privacy:
    safeguards_storage:
      type: external
      external_storage_id: estrg_01SDCCSbTxrXDpWc1phhtcfK
    human_review:
      type: disabled
  YAML
  ```

  ```python Python
  client = anthropic.Anthropic()

  workspace = client.beta.organization.workspaces.update(
      "wrkspc_01JwQvzr7rXLA5AGx3HKfFUJ",
      inference_data_privacy={
          "safeguards_storage": {
              "type": "external",
              "external_storage_id": "estrg_01SDCCSbTxrXDpWc1phhtcfK",
          },
          "human_review": {"type": "disabled"},
      },
      betas=["efs-2026-10-01"],
  )

  privacy = workspace.inference_data_privacy
  if privacy and privacy.safeguards_storage:
      print(f"safeguards_storage: {privacy.safeguards_storage.type}")
  ```

  ```typescript TypeScript
  const client = new Anthropic();

  const workspace = await client.beta.organization.workspaces.update(
    "wrkspc_01JwQvzr7rXLA5AGx3HKfFUJ",
    {
      inference_data_privacy: {
        safeguards_storage: {
          type: "external",
          external_storage_id: "estrg_01SDCCSbTxrXDpWc1phhtcfK"
        },
        human_review: { type: "disabled" }
      },
      betas: ["efs-2026-10-01"]
    }
  );

  const type = workspace.inference_data_privacy?.safeguards_storage?.type;
  console.log(`safeguards_storage: ${type}`);
  ```

  ```csharp C#
  using Anthropic.Models.Beta.Organization.Workspaces;

  AnthropicClient client = new();

  var workspace = await client.Beta.Organization.Workspaces.Update(
      "wrkspc_01JwQvzr7rXLA5AGx3HKfFUJ",
      new()
      {
          InferenceDataPrivacy = new()
          {
              SafeguardsStorage = new BetaExternalStorageMemberParam
              {
                  ExternalStorageID = "estrg_01SDCCSbTxrXDpWc1phhtcfK",
              },
              HumanReview = new() { Type = BetaAnthropicHumanReviewParamType.Disabled },
          },
          Betas = ["efs-2026-10-01"],
      }
  );

  var type = workspace.InferenceDataPrivacy?.SafeguardsStorage?.Type.Raw();
  Console.WriteLine($"safeguards_storage: {type}");
  ```

  ```go Go
  client := anthropic.NewClient()

  workspace, err := client.Beta.Organization.Workspaces.Update(
  	context.Background(),
  	"wrkspc_01JwQvzr7rXLA5AGx3HKfFUJ",
  	anthropic.BetaOrganizationWorkspaceUpdateParams{
  		InferenceDataPrivacy: anthropic.BetaInferenceDataPrivacyUpdateParam{
  			SafeguardsStorage: anthropic.BetaStorageMemberParamOfExternal("estrg_01SDCCSbTxrXDpWc1phhtcfK"),
  			HumanReview: anthropic.BetaAnthropicHumanReviewParam{
  				Type: anthropic.BetaAnthropicHumanReviewParamTypeDisabled,
  			},
  		},
  		Betas: []anthropic.AnthropicBeta{"efs-2026-10-01"},
  	},
  )
  if err != nil {
  	log.Fatal(err)
  }

  fmt.Printf("safeguards_storage: %s\n", workspace.InferenceDataPrivacy.SafeguardsStorage.Type)
  ```

  ```java Java
  import com.anthropic.models.beta.organization.workspaces.BetaAnthropicHumanReviewParam;
  import com.anthropic.models.beta.organization.workspaces.BetaInferenceDataPrivacyUpdateParam;
  import com.anthropic.models.beta.organization.workspaces.WorkspaceUpdateParams;

  void main() {
      AnthropicClient client = AnthropicOkHttpClient.fromEnv();

      var params = WorkspaceUpdateParams.builder()
          .inferenceDataPrivacy(BetaInferenceDataPrivacyUpdateParam.builder()
              .externalSafeguardsStorage("estrg_01SDCCSbTxrXDpWc1phhtcfK")
              .humanReview(BetaAnthropicHumanReviewParam.builder()
                  .type(BetaAnthropicHumanReviewParam.Type.DISABLED)
                  .build())
              .build())
          .addBeta("efs-2026-10-01")
          .build();
      var workspace = client.beta().organization().workspaces()
          .update("wrkspc_01JwQvzr7rXLA5AGx3HKfFUJ", params);

      IO.println("safeguards_storage: " + workspace.inferenceDataPrivacy()
          .flatMap(privacy -> privacy.safeguardsStorage())
          .map(storage -> storage.type().asString())
          .orElse(null));
  }
  ```

  ```php PHP
  $client = new Client();

  $workspace = $client->beta->organization->workspaces->update(
      workspaceID: 'wrkspc_01JwQvzr7rXLA5AGx3HKfFUJ',
      inferenceDataPrivacy: [
          'safeguardsStorage' => [
              'type' => 'external',
              'externalStorageID' => 'estrg_01SDCCSbTxrXDpWc1phhtcfK',
          ],
          'humanReview' => ['type' => 'disabled'],
      ],
      betas: ['efs-2026-10-01'],
  );

  echo "safeguards_storage: {$workspace->inferenceDataPrivacy?->safeguardsStorage?->type}\n";
  ```

  ```ruby Ruby
  client = Anthropic::Client.new

  workspace = client.beta.organization.workspaces.update(
    "wrkspc_01JwQvzr7rXLA5AGx3HKfFUJ",
    inference_data_privacy: {
      safeguards_storage: {
        type: :external,
        external_storage_id: "estrg_01SDCCSbTxrXDpWc1phhtcfK"
      },
      human_review: {
        type: :disabled
      }
    },
    betas: ["efs-2026-10-01"]
  )

  puts "safeguards_storage: #{workspace.inference_data_privacy&.safeguards_storage&.type}"
  ```

  ```rust Rust
  use anthropic::{
      Client,
      types::beta::{
          AnthropicBeta,
          organization::workspaces::{
              BetaAnthropicHumanReviewParam, BetaAnthropicHumanReviewParamType,
              BetaInferenceDataPrivacyUpdateParam, BetaStorageMemberParam, WorkspaceUpdateParams,
          },
      },
  };

  #[tokio::main]
  async fn main() -> anthropic::Result<()> {
      let client = Client::from_env()?;

      let storage = BetaStorageMemberParam::external("estrg_01SDCCSbTxrXDpWc1phhtcfK");
      let review = BetaAnthropicHumanReviewParam::new(BetaAnthropicHumanReviewParamType::Disabled);
      let privacy = BetaInferenceDataPrivacyUpdateParam::new()
          .safeguards_storage(storage)
          .human_review(review);
      let params = WorkspaceUpdateParams::new("wrkspc_01JwQvzr7rXLA5AGx3HKfFUJ")
          .inference_data_privacy(privacy)
          .add_beta(AnthropicBeta::Efs2026_10_01);
      let workspaces = client.beta().organization().workspaces();
      let workspace = workspaces.update(params).await?;

      if let Some(privacy) = workspace.inference_data_privacy
          && let Some(storage) = privacy.safeguards_storage
      {
          println!("safeguards_storage: {}", storage.kind());
      }
      Ok(())
  }
  ```
</CodeGroup>

When the request succeeds, your bucket’s status becomes `active`. The example request also sets `inference_data_privacy.human_review` to type `disabled`. EFS needs [Anthropic Human Review](https://platform.claude.com/docs/en/manage-claude/enterprise-frontier-safeguards/human-review-and-access-transparency#turn-off-anthropic-human-review) off, and in the Admin API an attach alone doesn’t turn it off. Your own team then reviews the workspace’s [Safety Cases](https://platform.claude.com/docs/en/manage-claude/enterprise-frontier-safeguards/flagged-cases).

An attach [doesn’t take effect right away](https://platform.claude.com/docs/en/manage-claude/enterprise-frontier-safeguards/external-storage#how-long-changes-take). Until it does, Sealed Safety Data from a workspace that had no [safety data bucket](https://platform.claude.com/docs/en/manage-claude/enterprise-frontier-safeguards/faq#glossary) might go to Anthropic-managed storage. Until 10 minutes after the first new object arrives, send only test requests with no sensitive data, because Anthropic’s servers don’t all pick up the change at once. To confirm that the attach has taken effect, watch for new objects arriving under `slab/` or `safeguards-data/slab/` in your bucket. Neither the `active` status nor reading the workspace back shows that the attach has taken effect. If another workspace already sends data to this bucket, new objects don’t show that this attach has taken effect, so ask your Anthropic account team before you send real traffic.

To move a workspace to another bucket, follow [Change your bucket](https://platform.claude.com/docs/en/manage-claude/enterprise-frontier-safeguards/external-storage-manage#change-your-bucket). At step 1, [register your new bucket](https://platform.claude.com/docs/en/manage-claude/enterprise-frontier-safeguards/external-storage#api-register) and [activate the bucket](https://platform.claude.com/docs/en/manage-claude/enterprise-frontier-safeguards/external-storage#api-activate). At step 2, send the attach request with the new bucket’s ID. If `transcripts_storage` names your old bucket, set it to the new bucket’s ID in the same request. Don’t [detach the old bucket](https://platform.claude.com/docs/en/manage-claude/enterprise-frontier-safeguards/external-storage-manage#api-stop) first, or new Sealed Safety Data can go to Anthropic-managed storage.

If the request fails, check `error.details.error_code`. Unless the `message` lists changes that were saved, a request that fails with one of these codes changes nothing:

* `human_review_on_with_external_storage`: Anthropic Human Review is on. Set `human_review` to type `disabled` in the same request.
* `approval_required`: Your organization doesn’t have Anthropic’s approval to turn off Anthropic Human Review.
* `baa_confirmation_required`: Your organization has a Business Associate Agreement (BAA). [Turn on EFS in the Claude Console](https://platform.claude.com/docs/en/manage-claude/enterprise-frontier-safeguards/setup-console#turn-on-efs-for-a-workspace) and select the checkbox about protected health information.
* `workspace_policy_violation`: Your organization’s policy refuses the request, for example because it requires Anthropic Human Review.
* `transcripts_storage_required`: [Set `transcripts_storage` too](https://platform.claude.com/docs/en/manage-claude/enterprise-frontier-safeguards/external-storage#api-attach-transcripts) in the same request.
* `storage_not_attachable`: Your bucket isn’t activated, or `external_storage_id` doesn’t name External Storage in your organization. [Activate your bucket](https://platform.claude.com/docs/en/manage-claude/enterprise-frontier-safeguards/external-storage#api-activate) or correct the ID, then send the request again. If the `message` gives another reason, contact your Anthropic account team.
* `storage_profile_mismatch`: Your bucket and the workspace must have the same user profile, or both have none. Do what the `message` says.

For more on attach errors, see [Troubleshooting on Manage customer-owned storage](https://platform.claude.com/docs/en/manage-claude/enterprise-frontier-safeguards/external-storage-manage#api-troubleshooting).

#### Send Transcripts and Safety Cases to a bucket

To send Transcripts and Safety Cases to your bucket, set `inference_data_privacy.transcripts_storage` to type `external` with the same ID as `safeguards_storage`. This field is the Claude Console’s **Safety Case and Transcript storage**. You can set both storage fields in the same request. If a check fails on either field, Anthropic stops the whole request. [Transcripts and Safety Cases in your bucket](https://platform.claude.com/docs/en/manage-claude/enterprise-frontier-safeguards/external-storage#case-and-transcript-bucket) says which buckets can receive them.

#### Create a workspace with your bucket already attached

To create a workspace with your bucket already attached, send the same `inference_data_privacy` (java, php: `inferenceDataPrivacy`; csharp, go: `InferenceDataPrivacy`) settings in a [Create Workspace](https://platform.claude.com/docs/en/api/beta/organization/workspaces/create) request. The new workspace uses EFS, even if your organization has Legacy ZDR. The attach still [doesn’t take effect right away](https://platform.claude.com/docs/en/manage-claude/enterprise-frontier-safeguards/external-storage#how-long-changes-take).

If the request returns one of these error codes, the workspace isn’t created:

* `approval_required`, `baa_confirmation_required`, `human_review_on_with_external_storage`, or `transcripts_storage_required`: See the same code in the errors for [an attach request](https://platform.claude.com/docs/en/manage-claude/enterprise-frontier-safeguards/external-storage#api-attach).
* `authorization_check_unavailable`: Wait the number of seconds in the `Retry-After` header. Then, send the request again.
* `grant_required`: If Anthropic approved only specific workspaces, that approval doesn’t cover a new one. If your organization has Legacy ZDR, contact your Anthropic account team. Otherwise, create the workspace without a bucket and ask your account team to have it approved. Then, [attach your bucket](https://platform.claude.com/docs/en/manage-claude/enterprise-frontier-safeguards/external-storage#api-attach).

If the request returns `workspace_created_incomplete`, the workspace exists, so don’t send the request again. See [Troubleshooting on Manage customer-owned storage](https://platform.claude.com/docs/en/manage-claude/enterprise-frontier-safeguards/external-storage-manage#api-troubleshooting).

</Where>

<Where cloud="claude" label="Claude Platform">

For the full steps, including the workspace’s other settings, see [Set up Enterprise Frontier Safeguards on Claude Platform](https://platform.claude.com/docs/en/manage-claude/enterprise-frontier-safeguards/setup-console#turn-on-efs-for-a-workspace).

</Where>

<Where cloud="aws" label="Claude Platform on AWS">

For the full steps, including the workspace’s other settings, see [Set up Enterprise Frontier Safeguards on Claude Platform on AWS](https://platform.claude.com/docs/en/manage-claude/enterprise-frontier-safeguards/setup-claude-platform-on-aws#turn-on-efs-for-a-workspace).

</Where>

You can use [a policy for new workspaces](https://platform.claude.com/docs/en/manage-claude/enterprise-frontier-safeguards/setup-console#set-organization-defaults) to require customer-owned storage for every new workspace that keeps Sealed Safety Data.

### Confirm that the change took effect

Before the workspace carries traffic that you need stored in your bucket, send test requests with no sensitive data until new objects arrive under `slab/` or `safeguards-data/slab/`. Then, wait 10 more minutes, because Anthropic’s servers don’t all pick up the change at once. Until that wait ends, send only test requests, because your Sealed Safety Data might go to Anthropic-managed storage. If another workspace already sends data to this bucket, new objects don’t show that this change took effect, so ask your Anthropic account team before you send real traffic. If no new objects have appeared under `slab/` or `safeguards-data/slab/` 4 hours after you make the change, contact your Anthropic account team.

The change doesn’t take effect right away. While you wait, the following are expected, even when setup succeeded:

* **The wait.** When a workspace with no bucket starts to use yours, the change usually takes effect within 10 minutes, but it can take longer. <Where cloud="claude" label="Claude Platform">If Messages API requests to the workspace return a 503 error with the code `storage_not_ready`, try again in a minute.</Where>
* **No new objects.** Until the change takes effect, new objects might not appear under `slab/` or `safeguards-data/slab/`, and your Sealed Safety Data from that workspace’s requests might go to Anthropic-managed storage. <Where cloud="claude" label="Claude Platform">One exception is an existing workspace on [Legacy Zero Data Retention (ZDR)](https://platform.claude.com/docs/en/manage-claude/enterprise-frontier-safeguards/faq#glossary) that gets its first bucket. Until the change takes effect, Anthropic retains no more of that workspace’s data than on Legacy ZDR.</Where>
* **An Active status with no objects.** Your bucket can show as **Active** in **Storage destinations** before the change takes effect, so **Active** doesn’t mean that objects are arriving.
* **Anthropic Human Review.** If the change also turns off Anthropic Human Review, that can take up to 2 hours. Until then, Anthropic’s review team might still review the workspace’s data.

If you later move a workspace to a different bucket or off EFS, that move doesn’t take effect right away either. After a move between two Amazon S3 buckets in one save or request, new Sealed Safety Data can still go to your old bucket for a while. That move doesn’t by itself send new data to Anthropic-managed storage. Keep your old bucket, and Anthropic’s access to it, as [Change or stop using your bucket](https://platform.claude.com/docs/en/manage-claude/enterprise-frontier-safeguards/external-storage-manage#change-or-stop-using-your-bucket) describes.

## Transcripts and Safety Cases in your bucket

To receive a workspace’s Transcripts and Safety Cases in your bucket, check that the bucket can receive them, then select it for the workspace. Transcripts and Safety Cases go to the same bucket, and you can’t choose one without the other.

<Where cloud="aws" label="Claude Platform on AWS">

[Set up Enterprise Frontier Safeguards on Claude Platform on AWS](https://platform.claude.com/docs/en/manage-claude/enterprise-frontier-safeguards/setup-claude-platform-on-aws) has the steps for **Safety Case and Transcript storage**.

</Where>

<Where cloud="gcp" label="Claude Models on Google Cloud (Anthropic managed)">

[Set up Enterprise Frontier Safeguards on Claude Models on Google Cloud (Anthropic managed)](https://platform.claude.com/docs/en/manage-claude/enterprise-frontier-safeguards/setup-claude-models-on-google-cloud-anthropic-managed#turn-on-efs-for-a-workspace) has the steps for **Safety Case and Transcript storage**.

</Where>

<Where cloud="claude" label="Claude Platform">

To find out whether a bucket can receive Transcripts and Safety Cases, look at the names of its roles:

* **Names that start with `anthropic-efs-<RoleDigest>-`:** The bucket can receive Transcripts and Safety Cases.
* **Fixed names, such as `anthropic-efs-ingest`:** The bucket can’t receive them. To receive them, [change to a new bucket](https://platform.claude.com/docs/en/manage-claude/enterprise-frontier-safeguards/external-storage-manage#change-your-bucket) and select it under both storage settings.

If the bucket can receive them, open the workspace’s [Data retention](https://platform.claude.com/data-controls/retention) page. If it shows **Safety Case and Transcript storage**, select the same bucket under that setting and under **Sealed Safety Data storage**. If you select a different bucket, it might not receive Transcripts and Safety Cases, even if the save succeeds. When you save, Anthropic checks that the bucket is set up for Transcripts and Safety Cases. If Anthropic refuses the bucket, the whole save stops. To fix it, see [Troubleshooting](https://platform.claude.com/docs/en/manage-claude/enterprise-frontier-safeguards/external-storage#troubleshooting). If the page doesn’t show **Safety Case and Transcript storage** with the **Enterprise Frontier Safeguards** card selected, contact your Anthropic account team.

Each kind of file has its own prefix:

| Prefix | What’s there | Who writes it |
| ----- | ----- | ----- |
| `transcripts/` | Transcripts | Anthropic |
| `review-cases/`, `review-summaries/`, and `review-notices/` | Safety Case files | Anthropic |
| `review-responses/` | Your team’s responses | Your team. No Anthropic role can write, change, or delete them. |

The setup file’s lifecycle rules expire all of these files after [the number of days set for each](https://platform.claude.com/docs/en/manage-claude/enterprise-frontier-safeguards/external-storage#create-the-bucket).

</Where>

### Give your team access to the bucket

To give your team access, add the following permissions to your own users’ IAM policies. Nothing that the setup file creates needs to change.

* **To read Transcripts and Safety Cases:** allow `s3:GetObject` under `transcripts/` and the review prefixes (`review-cases/`, `review-responses/`, `review-summaries/`, and `review-notices/`), `s3:ListBucket` on the bucket with an `s3:prefix` condition that limits it to those prefixes, and `kms:Decrypt` on the key. Don’t grant S3 access to any other prefix.
* **To read a file’s earlier versions:** also allow `s3:GetObjectVersion` and `s3:ListBucketVersions`, with the same limits.
* **To write responses under `review-responses/`:** also allow `s3:PutObject` on `review-responses/*` and `kms:GenerateDataKey` on the key. Write responses with the bucket’s default encryption, because Anthropic can’t read a response under another KMS key.

For the review process, see [Review Safety Cases](https://platform.claude.com/docs/en/manage-claude/enterprise-frontier-safeguards/flagged-cases).

## Troubleshooting

<AccordionGroup>
  <Accordion title="The CloudFormation deploy fails">
    If the deploy stops at once with an error about `Fn::Select`, the stack’s name and `RoleDigest` don’t match. Nothing changed, so run the dialog’s command exactly as shown. If you were updating a stack with another name, keep it as it is and contact your Anthropic account team.

    To find the reason for any other failure, either run the two read-only commands that the **Create in AWS** step shows below the deploy command, or open the stack’s **Events** tab in the AWS CloudFormation console.

    If the bucket name is taken, delete the failed stack and the storage destination, then connect a new storage destination with another bucket name. If the reason still isn’t clear, send all of the output to your Anthropic account team. Don’t add `--debug` to any command, because debug output can include your AWS session token.
  </Accordion>

  <Accordion title="The Terraform apply fails">
    If the first apply fails partway, run the same apply again to create what’s missing. If the apply fails because another AWS account already has a bucket with the name you entered, Terraform creates nothing, and running the apply again doesn’t help. Instead, delete the storage destination, connect a new storage destination with another bucket name, and apply with the commands that the dialog gives you for the new storage destination. If your own AWS account has the bucket from an earlier apply, keep the name, and either restore the folder’s state or run `terraform import`.
  </Accordion>

  <Accordion title="Test setup says that Anthropic couldn’t run the test">
    Run the test again in a few minutes. If the test keeps showing this message, tell your Anthropic account team.
  </Accordion>

  <Accordion title="Test setup says that Anthropic could not assume the verify role">
    With this problem, **Test setup** can show several failed checks. The first failed check’s message begins “Anthropic could not assume the verify role”, and the other messages say that a role “must have the setup template’s trust policy”. This can happen even when you created your bucket and the roles exactly as described.

    First, look at the names of your IAM roles. If this bucket has never passed **Test setup** and its roles have fixed names, such as `anthropic-efs-ingest`, your setup comes from an earlier setup file. Anthropic doesn’t accept a new bucket whose roles have fixed names, and changing the roles doesn’t make the test pass. Instead, do the following:

    1. Delete the storage destination.
    2. [Start again with **Connect storage**](https://platform.claude.com/docs/en/manage-claude/enterprise-frontier-safeguards/external-storage#create-the-bucket-and-roles), with a new bucket name, and use the file or the values that the dialog gives you. With Terraform, use a new folder, and don’t apply in the earlier one.
    3. Afterward, if no other bucket uses the earlier roles, you can remove them, as the step **Remove Anthropic’s access** in [Stop using your bucket](https://platform.claude.com/docs/en/manage-claude/enterprise-frontier-safeguards/external-storage-manage#stop-using-your-bucket) describes. Then, you can delete the unused bucket.

    If your roles don’t have fixed names, or this bucket has passed **Test setup** before, work through these checks:

    1. Check that your setup in AWS completed with the file or the values from the dialog. Check that the AWS account ID and the region you entered are the ones you deployed in. To change either, delete the storage destination and connect a new one. A copy of the file from anywhere else can create roles with other names, which the test can’t find. If you used one, delete the storage destination, connect a new one with a new bucket name, and use the file that the dialog gives you.

    2. Check that you ran the dialog’s command exactly as shown, so that the external ID and the role names are right. What to do depends on what you changed:

       * **The organization ID:** Run the dialog’s command again. If Terraform then stops because the organization ID changed, its message says what to add to the command. With CloudFormation, if your stack’s name differs from the one in the dialog’s command, follow the next item instead.

       * **`RoleDigest`, with CloudFormation:** Open the stack whose deploy succeeded in the AWS CloudFormation console. Check **Created time** on its **Stack info** tab and `BucketName` on its **Outputs** tab. What to do depends on what they show:

         * **Created time is when you first deployed for this bucket:** Delete the stack, which leaves its bucket and KMS key behind. Delete that unused bucket, and any failed stack that has the name in the dialog’s command. Then, run the dialog’s command with the dialog’s file.
         * **The stack is older than that, and shows another bucket:** Leave it alone, and run the dialog’s command for this bucket.
         * **The stack is older than that, and shows this bucket:** Your deploy changed another bucket’s stack. Run nothing more, and contact your Anthropic account team at once.

       * **The bucket name:** Tell your Anthropic account team.

    3. If the first two checks find nothing wrong, check whether [an AWS organization policy blocks Anthropic](https://platform.claude.com/docs/en/manage-claude/enterprise-frontier-safeguards/external-storage#if-an-aws-organization-policy-blocks-anthropic). A single policy that refuses Anthropic can cause every failed check. If a policy is the cause, the setup files need no change.

    After a fix, click **Test again**. If you closed the dialog, click **Finish setup** in **Storage destinations**, then click **Test setup**. If the test still fails, tell your Anthropic account team.
  </Accordion>

  <Accordion title="Test setup mentions another organization’s External Storage">
    This section applies when **Test setup** fails with one check whose message begins “Another organization’s External Storage”. The check fails when another Anthropic organization has used part of this setup, or when the bucket name is in use in a different AWS account. The check can also count storage destinations of a deleted organization.

    If another organization has used this AWS account, you can keep the account. First, check that you deployed the file that the dialog gives you for this bucket, then test again.

    If the test still fails, or no other organization has used this AWS account, use a new bucket name, with a key and roles of its own. Start again with **Connect storage**, because **Finish setup** keeps the AWS account and bucket name you entered. If the new bucket fails in the same way, tell your Anthropic account team.
  </Accordion>

  <Accordion title="Anthropic refuses your bucket when you save a workspace">
    The first time you select your bucket for a workspace and save, Anthropic repeats the checks from **Test setup**. If Anthropic refuses your bucket, one of those checks might have failed, for one of two reasons:

    * Something has changed since the test passed: a bucket setting, the bucket’s KMS key, an IAM role, or an AWS organization policy.
    * Another Anthropic organization has used part of this setup or, if your roles have fixed names, this AWS account.

    The Claude Console lists the failed checks in a dialog. If you selected a bucket under **Safety Case and Transcript storage**, no checks are listed, and the error doesn’t mention Human Review, go to the next problem, “Anthropic refuses your bucket under Safety Case and Transcript storage”.

    If the only failed check starts with “Another organization’s External Storage”, what to do depends on which setting the error is under:

    * **Safety Case and Transcript storage:** Contact your Anthropic account team.
    * **Sealed Safety Data storage:** Use a new bucket name, with a key and roles of its own. Then, [start again with **Connect storage**](https://platform.claude.com/docs/en/manage-claude/enterprise-frontier-safeguards/external-storage#create-the-bucket-and-roles).

    For any other failed check, fix the cause, then save the workspace again. If you can’t tell the cause, contact your Anthropic account team. If the error is under **Safety Case and Transcript storage**, follow the next problem, “Anthropic refuses your bucket under Safety Case and Transcript storage”.

    If the error says that Enterprise Frontier Safeguards needs Anthropic Human Review off, the save changed nothing. The same is true if the error says that Anthropic doesn’t offer Human Review of data in your own storage. Your organization needs Anthropic’s approval to turn off Anthropic Human Review, and your organization’s policy must not require Anthropic Human Review. If your organization lacks the approval, have an Organization Admin [accept the terms](https://platform.claude.com/docs/en/manage-claude/enterprise-frontier-safeguards/setup-console#get-access). If the terms aren’t offered, ask your Anthropic account team. If the policy requires Anthropic Human Review, ask an admin to change the policy. Under that policy, the **Enterprise Frontier Safeguards** card might show **Ineligible**. If neither applies, reload the page and save again. If the error comes back, contact your Anthropic account team.
  </Accordion>

  <Accordion title="Anthropic refuses your bucket under Safety Case and Transcript storage">
    If your bucket’s roles have fixed names, such as `anthropic-efs-ingest`, the bucket can’t receive Transcripts and Safety Cases, and trying again doesn’t help. <Where cloud="aws" label="Claude Platform on AWS">Ask your Anthropic account team before you do anything else.</Where> Don’t use [the setup file](https://platform.claude.com/docs/en/manage-claude/enterprise-frontier-safeguards/external-storage#get-the-setup-file) to update that bucket’s setup. To receive Transcripts and Safety Cases, [change to a new bucket](https://platform.claude.com/docs/en/manage-claude/enterprise-frontier-safeguards/external-storage-manage#change-your-bucket) and select it under both **Sealed Safety Data storage** and **Safety Case and Transcript storage** before you save. If the dialog gives you a file with fixed role names, don’t run it, and contact your Anthropic account team.

    If your bucket’s roles don’t have fixed names, fix what the failed checks list, then save the workspace again. If the only failed check starts with “Another organization’s External Storage”, contact your Anthropic account team. Also contact your Anthropic account team if the message says that the bucket can’t store Cases and transcripts, or that storage can’t be attached for transcripts yet.

    If the error says that Anthropic can’t check the bucket’s setup, or only that workspace settings failed to update, check that your bucket is still selected under both storage settings and save again. If the error comes back, contact your Anthropic account team.

    <Where cloud="claude" label="Claude Platform">

    To save only **Sealed Safety Data storage**, select **Not copied to your storage** under **Safety Case and Transcript storage** if the page offers that choice. If it doesn’t, contact your Anthropic account team.

    </Where>
  </Accordion>
</AccordionGroup>

## Template reference

Review the CloudFormation template or Terraform file that the **Create in AWS** step gives you before you run it. The file has each role’s full policy, with every action and condition.

To change when Safety Case files and your team’s responses expire, set `ReviewExpiryDays` (in Terraform, `review_expiry_days`), the one value that you can set yourself. It’s the number of days after which those files expire, up to 9,999. The default is 2,555, about 7 years. These rules apply, so read them before you change it:

* A summary expires after 28 days if that’s sooner.
* A file expires even if its review isn’t complete, so ask your Anthropic account team before you set a low number.
* A new number also applies to the files already in your bucket, so a lower number can expire older files and remove earlier versions.
* An expired, replaced, or deleted file stays as an earlier version for the same number of days again, or at most 3 days for a summary. To remove a file at once, delete all its versions.
* With Terraform, pass `review_expiry_days` on every apply. An apply without it goes back to the default.

<AccordionGroup>
  <Accordion title="What the roles can do with your bucket’s KMS key">
    Each KMS permission in [the table of roles](https://platform.claude.com/docs/en/manage-claude/enterprise-frontier-safeguards/external-storage#create-the-roles) applies only to the KMS key that the setup file creates for your bucket. `kms:GenerateDataKey` and `kms:Decrypt` also carry the `kms:ViaService` condition for Amazon S3 in your bucket’s region, so a role can encrypt and decrypt with the key only through Amazon S3, not by calling AWS KMS itself.
  </Accordion>

  <Accordion title="What a narrower AWS organization policy exception has to allow">
    A narrower exception has to allow two calls, `sts:AssumeRole` and `sts:SetSourceIdentity`. The calls come from IAM roles in Anthropic’s AWS account whose names start with `anthropic-storage-broker-` or `anthropic-review-broker-`. The calls go only to this setup’s roles, in the AWS account that holds your bucket, and the setup files allow Anthropic’s callers nothing else. Anthropic’s work in Amazon S3 and AWS KMS then runs as this setup’s roles, which are principals in your own AWS account. An exception that allows those two calls should be enough, but Anthropic has seen **Test setup** pass only with the account-wide exception. **Test setup** never tries the `review` role, so a passing test doesn’t show that your exception covers `anthropic-review-broker-`.
  </Accordion>
</AccordionGroup>

## Next steps

<CardGroup cols={3}>
  <Card title="Manage customer-owned storage" icon="database" href="https://platform.claude.com/docs/en/manage-claude/enterprise-frontier-safeguards/external-storage-manage">
    Check your bucket’s status, fix a bucket that stops working, and change or stop using it.
  </Card>

  <Where cloud="claude" label="Claude Platform">

  <Card title="Set up Enterprise Frontier Safeguards on Claude Platform" icon="settings" href="https://platform.claude.com/docs/en/manage-claude/enterprise-frontier-safeguards/setup-console">
    Select your storage destination for a workspace, then check your setup.
  </Card>

  </Where>

  <Where cloud="aws" label="Claude Platform on AWS">

  <Card title="Set up Enterprise Frontier Safeguards on Claude Platform on AWS" icon="settings" href="https://platform.claude.com/docs/en/manage-claude/enterprise-frontier-safeguards/setup-claude-platform-on-aws">
    Select your storage destination for a workspace, then check your setup.
  </Card>

  </Where>

  <Card title="Use a customer-managed key" icon="lock" href="https://platform.claude.com/docs/en/manage-claude/enterprise-frontier-safeguards/customer-managed-keys">
    Encrypt your data using a key you hold in your own key management service.
  </Card>
</CardGroup>

</Where>

<Where bucket="gcs" label="Google Cloud Storage">

## Set up customer-owned storage on Google Cloud Storage

A bucket in your own cloud account keeps a workspace’s [Sealed Safety Data](https://platform.claude.com/docs/en/manage-claude/enterprise-frontier-safeguards/customer-owned-storage#what-is-stored). <Where method="console" label="Claude Console">To set up the bucket, create it with Terraform and connect it in the Claude Console.</Where> <Where method="api" label="Admin API">To set up the bucket, register it with the Admin API, create it with a Terraform file from the Claude Console, and activate it with the Admin API.</Where> Your team can’t read Sealed Safety Data. Before you start, read [Use your Cloud Storage bucket in a workspace](https://platform.claude.com/docs/en/manage-claude/enterprise-frontier-safeguards/external-storage#gcs-use-your-bucket-in-a-workspace).

Setup has three parts:

1. [Check your Google Cloud organization policies](https://platform.claude.com/docs/en/manage-claude/enterprise-frontier-safeguards/external-storage#check-your-policies).
2. [Create and test the bucket](https://platform.claude.com/docs/en/manage-claude/enterprise-frontier-safeguards/external-storage#gcs-create-the-bucket).
3. [Use your Cloud Storage bucket in a workspace](https://platform.claude.com/docs/en/manage-claude/enterprise-frontier-safeguards/external-storage#gcs-use-your-bucket-in-a-workspace).

## Before you begin

Make sure that you have the following:

* **[Access to Enterprise Frontier Safeguards](https://platform.claude.com/docs/en/manage-claude/enterprise-frontier-safeguards/setup-console).** <Where cloud="claude" label="Claude Platform">If your organization has it, the [Programs](https://platform.claude.com/settings/programs) page in the Claude Console shows it with a **Configure** button.</Where>
* **A way to connect your bucket.** On Claude Platform, check that you can select **Google Cloud Storage** under **Connect storage**. **Connect storage** is on the [Data retention](https://platform.claude.com/data-controls/retention) page in the Claude Console, with **Organization** selected at the top. If you can’t select **Google Cloud Storage**, contact your Anthropic account team before you start part 1.
* **An Organization Admin** in the Claude Console, who gets the setup file and connects your bucket. <Where cloud="gcp" label="Claude Models on Google Cloud (Anthropic managed)">On Claude Models on Google Cloud (Anthropic managed), that’s someone with [`roles/claude.admin`](https://platform.claude.com/docs/en/build-with-claude/claude-models-on-google-cloud/anthropic-managed#using-the-claude-console) on the Google Cloud project whose organization will use this bucket.</Where>
* **A Google Cloud project** where no automation removes custom roles, grants, or buckets.
* **Tools:** [Terraform 1.9 or later](https://developer.hashicorp.com/terraform/install) and the [Google Cloud CLI](https://docs.cloud.google.com/sdk/docs/install-sdk).
* **Roles on the project:** Project Owner or all of `roles/storage.admin`, `roles/cloudkms.admin`, `roles/iam.roleAdmin`, and `roles/serviceusage.serviceUsageAdmin`.
* **A role for policy changes:** `roles/orgpolicy.policyAdmin` on the Google Cloud organization. Project Owner doesn’t include it.

<Where method="api" label="Admin API">

### Authenticate your requests

<Tabs>
  <Tab title="cURL">
    Every request on this page sends `anthropic-version: 2026-10-21` and `anthropic-beta: efs-2026-10-01`.

    Use an [access token with the `org:admin` scope](https://platform.claude.com/docs/en/manage-claude/admin-api-keys#get-a-token-with-the-org-admin-scope) for every request on this page. The account that it belongs to must have the admin role.

    The examples read an access token from `$ANTHROPIC_AUTH_TOKEN` and send it in the `authorization: Bearer` header. The token is short-lived: if a request returns a 401 error, get a new one.
  </Tab>

  <Tab title="CLI">
    Use an [access token with the `org:admin` scope](https://platform.claude.com/docs/en/manage-claude/admin-api-keys#get-a-token-with-the-org-admin-scope) for every request on this page. The account that it belongs to must have the admin role.

    Set `ANTHROPIC_AUTH_TOKEN` to the token, and unset `ANTHROPIC_API_KEY`. When both are set, the `ant` CLI sends the API key. The token is short-lived: if a request returns a 401 error, get a new one.

    The CLI sends your credential and the `anthropic-version` header for you. On the External Storage requests, it also sends `anthropic-beta: efs-2026-10-01`. On workspace requests that set `inference_data_privacy`, it doesn’t, so pass `efs-2026-10-01` with `--beta` yourself, as the attach and detach examples show.

    When the API refuses a request, the CLI prints the whole response body. Look there for `error.details.error_code`.
  </Tab>

  <Tab title="Python">
    Use an [access token with the `org:admin` scope](https://platform.claude.com/docs/en/manage-claude/admin-api-keys#get-a-token-with-the-org-admin-scope) for every request on this page. The account that it belongs to must have the admin role.

    Set `ANTHROPIC_AUTH_TOKEN` to the token, and unset `ANTHROPIC_API_KEY`. When both are set, the SDK sends the API key. The token is short-lived: if a request returns a 401 error, get a new one.

    The SDK sends your credential and the `anthropic-version` header for you. On the External Storage requests, it also sends `anthropic-beta: efs-2026-10-01`. On workspace requests that set `inference_data_privacy`, it doesn’t, so pass `efs-2026-10-01` to the SDK yourself, as the attach and detach examples show.

    When the API refuses a request, the SDK call fails with an error whose text holds the whole response body. Look there for `error.details.error_code`.
  </Tab>

  <Tab title="TypeScript">
    Use an [access token with the `org:admin` scope](https://platform.claude.com/docs/en/manage-claude/admin-api-keys#get-a-token-with-the-org-admin-scope) for every request on this page. The account that it belongs to must have the admin role.

    Set `ANTHROPIC_AUTH_TOKEN` to the token, and unset `ANTHROPIC_API_KEY`. When both are set, the SDK sends the API key. The token is short-lived: if a request returns a 401 error, get a new one.

    The SDK sends your credential and the `anthropic-version` header for you. On the External Storage requests, it also sends `anthropic-beta: efs-2026-10-01`. On workspace requests that set `inference_data_privacy`, it doesn’t, so pass `efs-2026-10-01` to the SDK yourself, as the attach and detach examples show.

    When the API refuses a request, the SDK call fails with an error whose text holds the whole response body. Look there for `error.details.error_code`.
  </Tab>

  <Tab title="C#">
    Use an [access token with the `org:admin` scope](https://platform.claude.com/docs/en/manage-claude/admin-api-keys#get-a-token-with-the-org-admin-scope) for every request on this page. The account that it belongs to must have the admin role.

    Set `ANTHROPIC_AUTH_TOKEN` to the token, and unset `ANTHROPIC_API_KEY`. When both are set, the SDK sends the API key. The token is short-lived: if a request returns a 401 error, get a new one.

    The SDK sends your credential and the `anthropic-version` header for you. On the External Storage requests, it also sends `anthropic-beta: efs-2026-10-01`. On workspace requests that set `inference_data_privacy`, it doesn’t, so pass `efs-2026-10-01` to the SDK yourself, as the attach and detach examples show.

    When the API refuses a request, the SDK call fails with an error whose text holds the whole response body. Look there for `error.details.error_code`.
  </Tab>

  <Tab title="Go">
    Use an [access token with the `org:admin` scope](https://platform.claude.com/docs/en/manage-claude/admin-api-keys#get-a-token-with-the-org-admin-scope) for every request on this page. The account that it belongs to must have the admin role.

    Set `ANTHROPIC_AUTH_TOKEN` to the token, and unset `ANTHROPIC_API_KEY`. When both are set, the SDK sends the API key. The token is short-lived: if a request returns a 401 error, get a new one.

    The SDK sends your credential and the `anthropic-version` header for you. On the External Storage requests, it also sends `anthropic-beta: efs-2026-10-01`. On workspace requests that set `inference_data_privacy`, it doesn’t, so pass `efs-2026-10-01` to the SDK yourself, as the attach and detach examples show.

    When the API refuses a request, the SDK call fails with an error whose text holds the whole response body. Look there for `error.details.error_code`.
  </Tab>

  <Tab title="Java">
    Use an [access token with the `org:admin` scope](https://platform.claude.com/docs/en/manage-claude/admin-api-keys#get-a-token-with-the-org-admin-scope) for every request on this page. The account that it belongs to must have the admin role.

    Set `ANTHROPIC_AUTH_TOKEN` to the token, and unset `ANTHROPIC_API_KEY`. When both are set, the SDK sends the API key. The token is short-lived: if a request returns a 401 error, get a new one.

    The SDK sends your credential and the `anthropic-version` header for you. On the External Storage requests, it also sends `anthropic-beta: efs-2026-10-01`. On workspace requests that set `inference_data_privacy`, it doesn’t, so pass `efs-2026-10-01` to the SDK yourself, as the attach and detach examples show.

    When the API refuses a request, the SDK call fails with an error whose text holds the whole response body. Look there for `error.details.error_code`.
  </Tab>

  <Tab title="PHP">
    Use an [access token with the `org:admin` scope](https://platform.claude.com/docs/en/manage-claude/admin-api-keys#get-a-token-with-the-org-admin-scope) for every request on this page. The account that it belongs to must have the admin role.

    Set `ANTHROPIC_AUTH_TOKEN` to the token, and unset `ANTHROPIC_API_KEY`. When both are set, the SDK sends the API key. The token is short-lived: if a request returns a 401 error, get a new one.

    The SDK sends your credential and the `anthropic-version` header for you. On the External Storage requests, it also sends `anthropic-beta: efs-2026-10-01`. On workspace requests that set `inference_data_privacy`, it doesn’t, so pass `efs-2026-10-01` to the SDK yourself, as the attach and detach examples show.

    When the API refuses a request, the SDK call fails with an error whose text holds the whole response body. Look there for `error.details.error_code`.
  </Tab>

  <Tab title="Ruby">
    Use an [access token with the `org:admin` scope](https://platform.claude.com/docs/en/manage-claude/admin-api-keys#get-a-token-with-the-org-admin-scope) for every request on this page. The account that it belongs to must have the admin role.

    Set `ANTHROPIC_AUTH_TOKEN` to the token, and unset `ANTHROPIC_API_KEY`. When both are set, the SDK sends the API key. The token is short-lived: if a request returns a 401 error, get a new one.

    The SDK sends your credential and the `anthropic-version` header for you. On the External Storage requests, it also sends `anthropic-beta: efs-2026-10-01`. On workspace requests that set `inference_data_privacy`, it doesn’t, so pass `efs-2026-10-01` to the SDK yourself, as the attach and detach examples show.

    When the API refuses a request, the SDK call fails with an error whose text holds the whole response body. Look there for `error.details.error_code`.
  </Tab>

  <Tab title="Rust">
    Turn on the SDK’s Admin API methods with `cargo add anthropic --features admin`.

    Use an [access token with the `org:admin` scope](https://platform.claude.com/docs/en/manage-claude/admin-api-keys#get-a-token-with-the-org-admin-scope) for every request on this page. The account that it belongs to must have the admin role.

    Set `ANTHROPIC_AUTH_TOKEN` to the token, and unset `ANTHROPIC_API_KEY`. When both are set, the SDK sends the API key. The token is short-lived: if a request returns a 401 error, get a new one.

    The SDK sends your credential and the `anthropic-version` header for you. On the External Storage requests, it also sends `anthropic-beta: efs-2026-10-01`. On workspace requests that set `inference_data_privacy`, it doesn’t, so pass `efs-2026-10-01` to the SDK yourself, as the attach and detach examples show.

    When the API refuses a request, the SDK call fails with an error whose text holds the whole response body. Look there for `error.details.error_code`.

    In Rust, the error’s text doesn’t hold the body, so call `error_code()` on the API error instead. [Catch errors by kind](https://platform.claude.com/docs/en/api/handle-errors#catch-errors-by-kind) shows how.
  </Tab>
</Tabs>

</Where>

## 1. Check your Google Cloud organization policies

In this step, you make sure that your Google Cloud organization’s policies let the setup file create its resources and give Anthropic access to your bucket.

### Allow the accounts

To let the setup file grant access to Anthropic, allow the following accounts if domain-restricted sharing is on. It’s the default in Google Cloud organizations created on or after May 3, 2024, and it allows IAM grants only to your organization’s members. If you don’t allow the accounts, the apply stops with an error such as “One or more users named in the policy do not belong to a permitted customer.”

The last account is your project’s own Cloud Storage service agent, which uses the bucket’s key:

* `anthropic-efs-ingest@anthropic-storage-us.iam.gserviceaccount.com`
* `anthropic-efs-read@anthropic-storage-us.iam.gserviceaccount.com`
* `anthropic-efs-maintenance@anthropic-storage-us.iam.gserviceaccount.com`
* `anthropic-efs-media-erasure@anthropic-storage-us.iam.gserviceaccount.com`
* `anthropic-efs-verify@anthropic-storage-us.iam.gserviceaccount.com`
* `anthropic-efs-transcripts@anthropic-storage-us.iam.gserviceaccount.com`
* `anthropic-efs-review@anthropic-storage-us.iam.gserviceaccount.com`
* `service-123456789012@gs-project-accounts.iam.gserviceaccount.com`, with your project’s number

In a policy, write `serviceAccount:` before each address. Change each constraint that applies to this project:

* **`constraints/iam.managed.allowedPolicyMembers`** lists single accounts. Add them all.

* **`constraints/iam.allowedPolicyMemberDomains`** lists whole organizations only. Choose one of these options:

  * On this project, enforce `constraints/iam.managed.allowedPolicyMembers` with your own organization and these accounts, then override `constraints/iam.allowedPolicyMemberDomains`.
  * Take the constraint off this project, apply, and put it back ([forcing account access](https://docs.cloud.google.com/organization-policy/restrict-domains#forcing_access)). Repeat at any later apply that adds or replaces a grant.

Allow up to 15 minutes for a policy change to take effect.

### Check your other policies

Check that your organization’s other policies give the setup what it needs:

| Policy | What the setup needs |
| ----- | ----- |
| `constraints/cloudkms.allowedProtectionLevels` | Allows `HSM` |
| `constraints/gcp.resourceLocations` | Allows your bucket’s [region](https://platform.claude.com/docs/en/manage-claude/enterprise-frontier-safeguards/external-storage#supported-regions) |
| `constraints/storage.softDeletePolicySeconds` | Allows 0 |
| `constraints/gcp.restrictCmekCryptoKeyProjects` | Allows this project |
| `constraints/storage.retentionPolicySeconds` | Doesn’t apply to this project |
| VPC Service Controls perimeter | An ingress rule admits Anthropic’s accounts, from any source, to `storage.googleapis.com` |
| IP filtering or an IAM deny policy | Doesn’t reach Anthropic’s accounts |

## 2. Create and test the bucket

In this step, you <Where method="console" label="Claude Console">download a Terraform file from the Claude Console, apply it, and test the result.</Where> <Where method="api" label="Admin API">register your bucket with the Admin API, download a Terraform file from the Claude Console, apply it, and activate your bucket with the Admin API.</Where> The file creates the bucket, an `HSM` Cloud KMS key that encrypts it, custom roles, and grants to Anthropic’s accounts. It also prepares the bucket to hold Transcripts and Safety Cases.

The bucket’s own lifecycle rules delete each object of Sealed Safety Data after it’s 28 days old and permanently remove it at least a day later.

<Warning>
  Anyone with the Viewer role on the project can download the objects in all its buckets, including any Transcripts and Safety Case files. Those files aren’t sealed, so anyone who downloads them can read them. Anyone with the Editor or Owner role can also change or delete the objects. Use one project for more than one Anthropic organization only if you accept that access.
</Warning>

<Where method="console" label="Claude Console">

1. On the [Data retention](https://platform.claude.com/data-controls/retention) page in the Claude Console, select **Organization** at the top and click **Connect storage**. Make sure that you’re in the Anthropic organization whose workspaces will use this bucket.

   * **On Claude Models on Google Cloud (Anthropic managed):** The dialog doesn’t ask for a provider, and it fills in the number of the project whose organization will use this bucket. If it does otherwise, you’re in the wrong organization. Open the Claude Console from that project.
   * **On Claude Platform:** Select **Google Cloud Storage**.
   * If **Connect storage** is missing or unavailable, or **Google Cloud Storage** shows **Not available yet**, contact your Anthropic account team.

2. Enter your project’s number, or check it if the dialog has filled it in. Then, enter a new bucket name that’s unlikely to be in use. Under **Google Cloud region**, keep `us-east5` or select [another region](https://platform.claude.com/docs/en/manage-claude/enterprise-frontier-safeguards/external-storage#supported-regions). After you click **Continue**, you can change these three values only by [deleting the storage destination](https://platform.claude.com/docs/en/manage-claude/enterprise-frontier-safeguards/external-storage#delete-a-storage-destination) and connecting it again.

3. Select **Terraform**, enter your project’s ID, and download `customer-bucket-setup-gcs.tf` to an empty folder.

4. In that folder, run the following commands. The dialog shows the two `terraform` commands with your own values.

</Where>

<Where method="api" label="Admin API">

### Register your bucket

Tell Anthropic which bucket you plan to use, so that the Claude Console can fill in your Terraform commands. Registering creates an External Storage, which is Anthropic’s record of your bucket. It creates nothing in Google Cloud. The Claude Console calls this record a storage destination.

<CodeGroup>
  ```bash cURL
  curl https://api.anthropic.com/v1/organizations/external_storage \
    -H "authorization: Bearer $ANTHROPIC_AUTH_TOKEN" \
    -H "anthropic-version: 2026-10-21" \
    -H "anthropic-beta: efs-2026-10-01" \
    -H "content-type: application/json" \
    -d '{
      "display_name": "Claude retention",
      "provider_config": {
        "type": "gcp",
        "project_number": "123456789012",
        "bucket_name": "acme-claude-retention",
        "region": "us-east5"
      }
    }'
  ```

  ```bash CLI
  ant beta:organization:external-storage create \
    --display-name "Claude retention" \
    --provider-config '{type: gcp, project_number: "123456789012", bucket_name: acme-claude-retention, region: us-east5}'
  ```

  ```python Python
  client = anthropic.Anthropic()

  storage = client.beta.organization.external_storage.create(
      display_name="Claude retention",
      provider_config={
          "type": "gcp",
          "project_number": "123456789012",
          "bucket_name": "acme-claude-retention",
          "region": "us-east5",
      },
  )

  print(f"id: {storage.id}")
  print(f"status: {storage.status.type}")
  ```

  ```typescript TypeScript
  const client = new Anthropic();

  const storage = await client.beta.organization.externalStorage.create({
    display_name: "Claude retention",
    provider_config: {
      type: "gcp",
      project_number: "123456789012",
      bucket_name: "acme-claude-retention",
      region: "us-east5"
    }
  });

  console.log(`id: ${storage.id}`);
  console.log(`status: ${storage.status.type}`);
  ```

  ```csharp C#
  using Anthropic.Models.Beta.Organization.ExternalStorage;

  AnthropicClient client = new();

  var storage = await client.Beta.Organization.ExternalStorage.Create(new()
  {
      DisplayName = "Claude retention",
      ProviderConfig = new BetaGcpExternalStorageConfigParam
      {
          ProjectNumber = "123456789012",
          BucketName = "acme-claude-retention",
          Region = "us-east5",
      },
  });

  Console.WriteLine($"id: {storage.ID}");
  Console.WriteLine($"status: {storage.Status.Type.Raw()}");
  ```

  ```go Go
  client := anthropic.NewClient()

  storage, err := client.Beta.Organization.ExternalStorage.New(
  	context.Background(),
  	anthropic.BetaOrganizationExternalStorageNewParams{
  		DisplayName: anthropic.String("Claude retention"),
  		ProviderConfig: anthropic.BetaOrganizationExternalStorageNewParamsProviderConfigUnion{
  			OfGCP: &anthropic.BetaGCPExternalStorageConfigParam{
  				ProjectNumber: "123456789012",
  				BucketName:    "acme-claude-retention",
  				Region:        "us-east5",
  			},
  		},
  	},
  )
  if err != nil {
  	log.Fatal(err)
  }

  fmt.Printf("id: %s\n", storage.ID)
  fmt.Printf("status: %s\n", storage.Status.Type)
  ```

  ```java Java
  import com.anthropic.models.beta.organization.externalstorage.BetaGcpExternalStorageConfigParam;
  import com.anthropic.models.beta.organization.externalstorage.ExternalStorageCreateParams;

  void main() {
      AnthropicClient client = AnthropicOkHttpClient.fromEnv();

      var params = ExternalStorageCreateParams.builder()
          .displayName("Claude retention")
          .providerConfig(BetaGcpExternalStorageConfigParam.builder()
              .projectNumber("123456789012")
              .bucketName("acme-claude-retention")
              .region("us-east5")
              .build())
          .build();
      var storage = client.beta().organization().externalStorage().create(params);

      IO.println("id: " + storage.id());
      IO.println("status: " + storage.status().type());
  }
  ```

  ```php PHP
  $client = new Client();

  $storage = $client->beta->organization->externalStorage->create(
      displayName: 'Claude retention',
      providerConfig: [
          'type' => 'gcp',
          'projectNumber' => '123456789012',
          'bucketName' => 'acme-claude-retention',
          'region' => 'us-east5',
      ],
  );

  echo "id: {$storage->id}\n";
  echo "status: {$storage->status->type}\n";
  ```

  ```ruby Ruby
  client = Anthropic::Client.new

  storage = client.beta.organization.external_storage.create(
    display_name: "Claude retention",
    provider_config: {
      type: :gcp,
      project_number: "123456789012",
      bucket_name: "acme-claude-retention",
      region: "us-east5"
    }
  )

  puts "id: #{storage.id}"
  puts "status: #{storage.status.type}"
  ```

  ```rust Rust
  use anthropic::{
      Client,
      types::beta::organization::external_storage::{
          BetaGcpExternalStorageConfigParam, ExternalStorageCreateParams,
      },
  };

  #[tokio::main]
  async fn main() -> anthropic::Result<()> {
      let client = Client::from_env()?;

      let config = BetaGcpExternalStorageConfigParam::builder()
          .project_number("123456789012")
          .bucket_name("acme-claude-retention")
          .region("us-east5")
          .build();
      let params = ExternalStorageCreateParams::new(config).display_name("Claude retention");
      let external_storage = client.beta().organization().external_storage();
      let storage = external_storage.create(params).await?;

      println!("id: {}", storage.id);
      println!("status: {}", storage.status.kind());
      Ok(())
  }
  ```
</CodeGroup>

Set these fields in `provider_config`:

* `type`: `gcp`.
* `project_number`: your Google Cloud project’s number, as a string. Anthropic refuses a project ID.
* `bucket_name`: a new name, because the Terraform file creates your bucket. Use 3 to 63 lowercase letters, digits, and hyphens, starting and ending with a letter or digit. The name can’t start with `goog` or contain `google`.
* `region`: a single [supported region](https://platform.claude.com/docs/en/manage-claude/enterprise-frontier-safeguards/external-storage#supported-regions), not a dual-region or multi-region. **Connect storage** in the Claude Console lists them.

The response has the `id` that later steps use:

```json
{
  "type": "external_storage",
  "id": "estrg_01SDCCSbTxrXDpWc1phhtcfK",
  "display_name": "Claude retention",
  "user_profile_id": null,
  "provider_config": {
    "type": "gcp",
    "project_number": "123456789012",
    "bucket_name": "acme-claude-retention",
    "region": "us-east5"
  },
  "status": {
    "type": "pending_configuration"
  },
  "setup_template_version": null,
  "created_at": "2026-10-08T17:00:00Z",
  "updated_at": "2026-10-08T17:00:00Z"
}
```

To change a field in `provider_config` before any workspace uses your bucket, [delete the External Storage](https://platform.claude.com/docs/en/manage-claude/enterprise-frontier-safeguards/external-storage#delete-a-storage-destination) and register your bucket again.

If the request fails, check `error.details.error_code`:

| Error code | What it means and what to do |
| ----- | ----- |
| `provider_not_allowed` | Customer-owned storage on Google Cloud Storage isn’t available for your organization. Contact your Anthropic account team. |
| `grant_required` | Anthropic hasn’t approved your organization to use customer-owned storage. [Troubleshooting for the Admin API](https://platform.claude.com/docs/en/manage-claude/enterprise-frontier-safeguards/external-storage-manage#api-troubleshooting) says what to check before you contact your Anthropic account team. |
| `organization_not_eligible` | Anthropic doesn’t offer customer-owned storage to your organization. The `message` says why, or asks you to contact your Anthropic account team. |
| `unsupported_region` | Use `us-east5` or another region from **Connect storage**. |
| `storage_already_registered` | Your organization already registered this bucket. Find its External Storage with `GET /v1/organizations/external_storage`, and use that `id`. |

### Get the Terraform file

1. On the [Data retention](https://platform.claude.com/data-controls/retention) page in the Claude Console, select **Organization** at the top. Make sure that you’re in the Anthropic organization that registered your bucket.
2. Click **Finish setup** beside the bucket you registered.
3. Select **Terraform**, enter your project’s ID, and download `customer-bucket-setup-gcs.tf` to an empty folder.
4. In that folder, run the following commands. The dialog shows the two `terraform` commands with your own values.

</Where>

```bash
gcloud auth login
gcloud auth application-default login
gcloud services enable storage.googleapis.com --project acme-claude-storage
gcloud services enable cloudkms.googleapis.com --project acme-claude-storage
gcloud services enable iam.googleapis.com --project acme-claude-storage

terraform init
terraform apply \
  -var "project_id=acme-claude-storage" \
  -var "project_number=123456789012" \
  -var "organization_id=8a3f2c1e-5b7d-4e9a-a1c6-2f4e8d0b7c35" \
  -var "bucket_name=acme-claude-retention" \
  -var "region=us-east5"
```

On your first apply, at `Enter a value:`, answer `yes` only if the plan shows `Plan: 42 to add, 0 to change, 0 to destroy.` If it doesn’t, answer `no`, download the file again over the old one, and run both `terraform` commands again. If the plan still differs, contact your Anthropic account team.

Keep the whole folder and the apply command. The Claude Console doesn’t show the command again once <Where method="console" label="Claude Console">the test passes</Where> <Where method="api" label="Admin API">your bucket is activated</Where>.

<Where method="console" label="Claude Console">

After the apply, wait 10 minutes for the grants to take effect, then click **Test setup** and wait for **Ready**.

</Where>

<Where method="api" label="Admin API">

After the apply, wait 10 minutes for the grants to take effect, then [activate your bucket](https://platform.claude.com/docs/en/manage-claude/enterprise-frontier-safeguards/external-storage#gcs-api-activate).

</Where>

<Warning title="Leave what the file created as it is">
  If you change what the file created, you can lose data or end Anthropic’s access to your bucket.
</Warning>

In particular, don’t:

* Add a lifecycle rule that deletes objects.
* Turn off versioning.
* Change or remove the file’s rules, roles, grants, or labels.
* Turn on soft delete, a retention policy, object retention, a default hold, or Requester Pays.
* Change the bucket’s default key.
* Disable or destroy the key or its versions, or remove its grant to Cloud Storage. Objects would become unreadable.
* Change, move, delete, or add objects in the folder named after your Anthropic organization ID. The exception is your team’s [response files](https://platform.claude.com/docs/en/manage-claude/enterprise-frontier-safeguards/safety-case-files#response-file), which go under `review-responses/` in that folder.
* Remove `prevent_destroy` from the file.
* Run `terraform taint` or `terraform apply -replace=...` on a grant.

<Where method="api" label="Admin API">

### Activate your bucket

Ask Anthropic to check your setup. The request has no body:

<CodeGroup>
  ```bash cURL
  curl -X POST https://api.anthropic.com/v1/organizations/external_storage/estrg_01SDCCSbTxrXDpWc1phhtcfK/activate \
    -H "authorization: Bearer $ANTHROPIC_AUTH_TOKEN" \
    -H "anthropic-version: 2026-10-21" \
    -H "anthropic-beta: efs-2026-10-01"
  ```

  ```bash CLI
  ant beta:organization:external-storage activate \
    --external-storage-id estrg_01SDCCSbTxrXDpWc1phhtcfK
  ```

  ```python Python
  client = anthropic.Anthropic()

  storage = client.beta.organization.external_storage.activate(
      "estrg_01SDCCSbTxrXDpWc1phhtcfK"
  )

  print(f"status: {storage.status.type}")
  ```

  ```typescript TypeScript
  const client = new Anthropic();

  const storage = await client.beta.organization.externalStorage.activate(
    "estrg_01SDCCSbTxrXDpWc1phhtcfK"
  );

  console.log(`status: ${storage.status.type}`);
  ```

  ```csharp C#
  AnthropicClient client = new();

  var storage = await client.Beta.Organization.ExternalStorage.Activate(
      "estrg_01SDCCSbTxrXDpWc1phhtcfK"
  );

  Console.WriteLine($"status: {storage.Status.Type.Raw()}");
  ```

  ```go Go
  client := anthropic.NewClient()

  storage, err := client.Beta.Organization.ExternalStorage.Activate(
  	context.Background(),
  	"estrg_01SDCCSbTxrXDpWc1phhtcfK",
  	anthropic.BetaOrganizationExternalStorageActivateParams{},
  )
  if err != nil {
  	log.Fatal(err)
  }

  fmt.Printf("status: %s\n", storage.Status.Type)
  ```

  ```java Java
  AnthropicClient client = AnthropicOkHttpClient.fromEnv();

  var storage = client.beta().organization().externalStorage()
      .activate("estrg_01SDCCSbTxrXDpWc1phhtcfK");

  IO.println("status: " + storage.status().type());
  ```

  ```php PHP
  $client = new Client();

  $storage = $client->beta->organization->externalStorage->activate(
      externalStorageID: 'estrg_01SDCCSbTxrXDpWc1phhtcfK',
  );

  echo "status: {$storage->status->type}\n";
  ```

  ```ruby Ruby
  client = Anthropic::Client.new

  storage = client.beta.organization.external_storage.activate("estrg_01SDCCSbTxrXDpWc1phhtcfK")

  puts "status: #{storage.status.type}"
  ```

  ```rust Rust
  let client = Client::from_env()?;

  let external_storage = client.beta().organization().external_storage();
  let storage = external_storage
      .activate("estrg_01SDCCSbTxrXDpWc1phhtcfK")
      .await?;

  println!("status: {}", storage.status.kind());
  ```
</CodeGroup>

If every check passes, the status becomes `available`. **Test setup** in the Claude Console sends the same request.

If a check fails, the request returns a 400 error with `error.details.error_code` set to `storage_verification_failed`. Do what each `message` in `error.details.failed_checks` says. If you apply again, wait 10 minutes. Then, send the request again. If a `message` says to create new External Storage, activate the new one instead. For common failures, see [If an apply or Test setup fails](https://platform.claude.com/docs/en/manage-claude/enterprise-frontier-safeguards/external-storage#if-an-apply-fails) and [Update a bucket from an earlier setup file](https://platform.claude.com/docs/en/manage-claude/enterprise-frontier-safeguards/external-storage#update-a-bucket). [Troubleshooting for the Admin API](https://platform.claude.com/docs/en/manage-claude/enterprise-frontier-safeguards/external-storage-manage#api-troubleshooting) covers `grant_required` and other errors.

If Anthropic refuses your bucket’s region, project number, or bucket name, the request returns a 400 error with no `error.details.error_code`. Its `message` says what to do.

If this request, or the attach request in part 3, returns a 503 error with no `error.details.error_code`, Anthropic couldn’t run its check. Try again in a few minutes. If the error continues, contact your Anthropic account team.

</Where>

### Supported regions

You can use any region in the **Google Cloud region** list of the **Connect storage** dialog. Anthropic recommends `us-east5` because Anthropic reads and writes your bucket from `us-east5`. A bucket in another region can affect your network transfer costs. Your bucket’s region determines where your cloud provider stores the bucket’s objects. It doesn’t change [where model inference runs](https://platform.claude.com/docs/en/manage-claude/data-residency#inference-geo) or where Anthropic processes your data.

### If an apply or Test setup fails

To fix a failure, find it in this table and do what it says. For any other failure, apply again from the same folder with the same values.

| What you see | What to do |
| ----- | ----- |
| In a new project, Google Cloud refuses a grant or the bucket. | Wait 10 minutes, then apply again. |
| Google Cloud refuses a grant to an Anthropic account or to Cloud Storage. | [Allow the accounts](https://platform.claude.com/docs/en/manage-claude/enterprise-frontier-safeguards/external-storage#allow-the-accounts), then apply again. |
| An organization policy refuses the key or the bucket. | [Check your other policies](https://platform.claude.com/docs/en/manage-claude/enterprise-frontier-safeguards/external-storage#check-your-other-policies), then apply again. |
| “Instance cannot be destroyed.” or “organization\_id differs from the value that Terraform’s state keeps” | Pass the first apply’s values. If its `organization_id` was wrong, change nothing and contact your Anthropic account team. |
| A grant “is tainted, so must be replaced.” | Don’t apply the plan. If the grant is in Google Cloud, run `terraform untaint` with its address. If not, run `terraform state rm` with its address and apply again. |
| The bucket’s name is already taken. | [Delete the storage destination](https://platform.claude.com/docs/en/manage-claude/enterprise-frontier-safeguards/external-storage#delete-a-storage-destination), then start again from [Create and test the bucket](https://platform.claude.com/docs/en/manage-claude/enterprise-frontier-safeguards/external-storage#gcs-create-the-bucket) with a new name and a new empty folder. The first apply’s key and roles stay in your project. |
| **Test setup**, or the activate request, says that another organization has used this bucket. | [Delete the storage destination](https://platform.claude.com/docs/en/manage-claude/enterprise-frontier-safeguards/external-storage#delete-a-storage-destination), then start again from [Create and test the bucket](https://platform.claude.com/docs/en/manage-claude/enterprise-frontier-safeguards/external-storage#gcs-create-the-bucket) with a new bucket name and a new empty folder. The first apply’s bucket, key, and roles stay where they are. |

### Update a bucket from an earlier setup file

If **Test setup**, or the activate request, says that the bucket comes from an earlier setup template, update the bucket with the current file:

1. Wherever you listed Anthropic’s accounts, add any that are new in [Allow the accounts](https://platform.claude.com/docs/en/manage-claude/enterprise-frontier-safeguards/external-storage#allow-the-accounts).
2. Click **Finish setup**, enter your project’s ID, and download the file over the old one in your folder.
3. Run `terraform init`, then your apply command with the same values. If the plan fails or would destroy or replace anything, answer `no` and contact your Anthropic account team.
4. Wait 10 minutes, then <Where method="console" label="Claude Console">click **Test setup**</Where> <Where method="api" label="Admin API">[activate your bucket](https://platform.claude.com/docs/en/manage-claude/enterprise-frontier-safeguards/external-storage#gcs-api-activate) again</Where>.

### Delete a storage destination

<Where method="console" label="Claude Console">

To delete a storage destination that shows **Needs setup** or **Ready**, select **Delete** in its row menu under **Storage destinations**. The bucket and Anthropic’s grants stay in your project.

</Where>

<Where method="api" label="Admin API">

You can delete an External Storage only if no workspace has ever used it. Its status is then `pending_configuration` or `available`, and Anthropic deletes it at once. The delete leaves your bucket and Anthropic’s grants in your project.

<CodeGroup>
  ```bash cURL
  curl -X DELETE https://api.anthropic.com/v1/organizations/external_storage/estrg_01SDCCSbTxrXDpWc1phhtcfK \
    -H "authorization: Bearer $ANTHROPIC_AUTH_TOKEN" \
    -H "anthropic-version: 2026-10-21" \
    -H "anthropic-beta: efs-2026-10-01"
  ```

  ```bash CLI
  ant beta:organization:external-storage delete \
    --external-storage-id estrg_01SDCCSbTxrXDpWc1phhtcfK
  ```

  ```python Python
  client = anthropic.Anthropic()

  deleted = client.beta.organization.external_storage.delete(
      "estrg_01SDCCSbTxrXDpWc1phhtcfK"
  )

  print(f"id: {deleted.id}")
  ```

  ```typescript TypeScript
  const client = new Anthropic();

  const deleted = await client.beta.organization.externalStorage.delete(
    "estrg_01SDCCSbTxrXDpWc1phhtcfK"
  );

  console.log(`id: ${deleted.id}`);
  ```

  ```csharp C#
  AnthropicClient client = new();

  var deleted = await client.Beta.Organization.ExternalStorage.Delete(
      "estrg_01SDCCSbTxrXDpWc1phhtcfK"
  );

  Console.WriteLine($"id: {deleted.ID}");
  ```

  ```go Go
  client := anthropic.NewClient()

  deleted, err := client.Beta.Organization.ExternalStorage.Delete(
  	context.Background(),
  	"estrg_01SDCCSbTxrXDpWc1phhtcfK",
  	anthropic.BetaOrganizationExternalStorageDeleteParams{},
  )
  if err != nil {
  	log.Fatal(err)
  }

  fmt.Printf("id: %s\n", deleted.ID)
  ```

  ```java Java
  AnthropicClient client = AnthropicOkHttpClient.fromEnv();

  var deleted = client.beta().organization().externalStorage()
      .delete("estrg_01SDCCSbTxrXDpWc1phhtcfK");

  IO.println("id: " + deleted.id());
  ```

  ```php PHP
  $client = new Client();

  $deleted = $client->beta->organization->externalStorage->delete(
      externalStorageID: 'estrg_01SDCCSbTxrXDpWc1phhtcfK',
  );

  echo "id: {$deleted->id}\n";
  ```

  ```ruby Ruby
  client = Anthropic::Client.new

  deleted = client.beta.organization.external_storage.delete("estrg_01SDCCSbTxrXDpWc1phhtcfK")

  puts "id: #{deleted.id}"
  ```

  ```rust Rust
  let client = Client::from_env()?;

  let external_storage = client.beta().organization().external_storage();
  let deleted = external_storage
      .delete("estrg_01SDCCSbTxrXDpWc1phhtcfK")
      .await?;

  println!("id: {}", deleted.external_storage_id);
  ```
</CodeGroup>

If the delete fails, check `error.details.error_code`:

| Error code | What it means and what to do |
| ----- | ----- |
| `external_storage_in_use` | A workspace has used your bucket. Its status stays `active` or `draining`, even after the last detach. Contact your Anthropic account team. |
| `external_storage_in_workspace_policy` | [Your organization’s policy](https://platform.claude.com/docs/en/manage-claude/enterprise-frontier-safeguards/setup-console#set-organization-defaults) lists your bucket. Remove the bucket from the policy in the Claude Console, then send the delete again. |

</Where>

## 3. Use your Cloud Storage bucket in a workspace

<Where method="console" label="Claude Console">

Once your bucket passes its test, select it for each workspace that should use it. <Where cloud="gcp" label="Claude Models on Google Cloud (Anthropic managed)">If your organization has a Legacy Zero Data Retention (ZDR) arrangement, use a new workspace, and select the **Enterprise Frontier Safeguards** card and your bucket as you create it.</Where>

</Where>

<Where method="api" label="Admin API">

Once your bucket is activated, attach it to each workspace that should use it. If a workspace is on [Legacy Zero Data Retention (ZDR)](https://platform.claude.com/docs/en/manage-claude/enterprise-frontier-safeguards/faq#glossary), attaching your bucket moves the workspace to EFS. If the request fails and its `message` says the workspace can’t move to your own storage, [create a workspace with your bucket already attached](https://platform.claude.com/docs/en/manage-claude/enterprise-frontier-safeguards/external-storage#gcs-api-create-workspace-attached) instead.

</Where>

With EFS, Anthropic Human Review is always off, so reviewing [Safety Cases](https://platform.claude.com/docs/en/manage-claude/enterprise-frontier-safeguards/flagged-cases) is your own team’s job.

<Where method="console" label="Claude Console">

Before you select the bucket, check that you’re in the Anthropic organization whose workspaces will use it. Once you save or create a workspace with the bucket selected, you can’t delete the storage destination. After that, no other Anthropic organization can use the bucket for customer-owned storage.

</Where>

<Where method="api" label="Admin API">

Before you send the attach request, check that your key or token belongs to the organization whose workspaces will use your bucket. After the first successful attach request, you can’t delete the External Storage. From then on, no other Anthropic organization can use your bucket for customer-owned storage.

</Where>

<Warning>
  Talk to your Anthropic account team before you <Where method="console" label="Claude Console">select</Where> <Where method="api" label="Admin API">attach</Where> the bucket if:

  <Where cloud="gcp" label="Claude Models on Google Cloud (Anthropic managed)">

  * **Your organization uses Legacy Zero Data Retention.** Sealed Safety Data [might go to Anthropic-managed storage at first](https://platform.claude.com/docs/en/manage-claude/enterprise-frontier-safeguards/external-storage#confirm-that-objects-arrive).

  </Where>

  * **You want more than one bucket or many workspaces.** Anthropic limits the number of each. If you go over a limit, data doesn’t arrive in your bucket, and the Claude Console shows no error.
</Warning>

Attaching a [customer-managed key](https://platform.claude.com/docs/en/manage-claude/enterprise-frontier-safeguards/customer-managed-keys#attach-a-customer-managed-key) to the workspace is permanent. Use a different key from the bucket’s own key.

<Where method="console" label="Claude Console">

On the workspace’s [Data retention](https://platform.claude.com/data-controls/retention) page, select the **Enterprise Frontier Safeguards** card, then select your bucket under **Sealed Safety Data storage**. **Safety Case and Transcript storage** sets the bucket for Transcripts and Safety Cases, which aren’t sealed, so your team can read them. If the page shows that setting, you can select the same bucket. <Where cloud="gcp" label="Claude Models on Google Cloud (Anthropic managed)">Your save fails if you don’t select a bucket under that setting. If the page doesn’t show the setting, contact your Anthropic account team before you save.</Where> Then, save the workspace. If Anthropic refuses your bucket when you save, contact your Anthropic account team before you connect another bucket. <Where cloud="claude" label="Claude Platform">For the full steps, see [Set up Enterprise Frontier Safeguards on Claude Platform](https://platform.claude.com/docs/en/manage-claude/enterprise-frontier-safeguards/setup-console#turn-on-efs-for-a-workspace).</Where> <Where cloud="gcp" label="Claude Models on Google Cloud (Anthropic managed)">For the full steps, see [Set up Enterprise Frontier Safeguards on Claude Models on Google Cloud (Anthropic managed)](https://platform.claude.com/docs/en/manage-claude/enterprise-frontier-safeguards/setup-claude-models-on-google-cloud-anthropic-managed#turn-on-efs-for-a-workspace).</Where>

</Where>

<Where method="api" label="Admin API">

### Attach your bucket to a workspace

To attach your bucket, update the workspace with `POST /v1/organizations/workspaces/{workspace_id}` and set `inference_data_privacy.safeguards_storage` to type `external` with your bucket’s `id`. This field is the Claude Console’s **Sealed Safety Data storage**. To find a workspace’s ID, [list your workspaces](https://platform.claude.com/docs/en/api/organization/workspaces/list).

<CodeGroup>
  ```bash cURL
  curl https://api.anthropic.com/v1/organizations/workspaces/wrkspc_01AbCdEfGhJkLmNpQrStUvWx \
    -H "authorization: Bearer $ANTHROPIC_AUTH_TOKEN" \
    -H "anthropic-version: 2026-10-21" \
    -H "anthropic-beta: efs-2026-10-01" \
    -H "content-type: application/json" \
    -d '{
      "inference_data_privacy": {
        "safeguards_storage": {
          "type": "external",
          "external_storage_id": "estrg_01SDCCSbTxrXDpWc1phhtcfK"
        },
        "human_review": {
          "type": "disabled"
        }
      }
    }'
  ```

  ```bash CLI
  ant beta:organization:workspaces update \
    --workspace-id wrkspc_01AbCdEfGhJkLmNpQrStUvWx \
    --beta efs-2026-10-01 <<YAML
  inference_data_privacy:
    safeguards_storage:
      type: external
      external_storage_id: estrg_01SDCCSbTxrXDpWc1phhtcfK
    human_review:
      type: disabled
  YAML
  ```

  ```python Python
  client = anthropic.Anthropic()

  workspace = client.beta.organization.workspaces.update(
      "wrkspc_01AbCdEfGhJkLmNpQrStUvWx",
      inference_data_privacy={
          "safeguards_storage": {
              "type": "external",
              "external_storage_id": "estrg_01SDCCSbTxrXDpWc1phhtcfK",
          },
          "human_review": {"type": "disabled"},
      },
      betas=["efs-2026-10-01"],
  )

  privacy = workspace.inference_data_privacy
  if privacy and privacy.safeguards_storage:
      print(f"safeguards_storage: {privacy.safeguards_storage.type}")
  ```

  ```typescript TypeScript
  const client = new Anthropic();

  const workspace = await client.beta.organization.workspaces.update(
    "wrkspc_01AbCdEfGhJkLmNpQrStUvWx",
    {
      inference_data_privacy: {
        safeguards_storage: {
          type: "external",
          external_storage_id: "estrg_01SDCCSbTxrXDpWc1phhtcfK"
        },
        human_review: { type: "disabled" }
      },
      betas: ["efs-2026-10-01"]
    }
  );

  const type = workspace.inference_data_privacy?.safeguards_storage?.type;
  console.log(`safeguards_storage: ${type}`);
  ```

  ```csharp C#
  using Anthropic.Models.Beta.Organization.Workspaces;

  AnthropicClient client = new();

  var workspace = await client.Beta.Organization.Workspaces.Update(
      "wrkspc_01AbCdEfGhJkLmNpQrStUvWx",
      new()
      {
          InferenceDataPrivacy = new()
          {
              SafeguardsStorage = new BetaExternalStorageMemberParam
              {
                  ExternalStorageID = "estrg_01SDCCSbTxrXDpWc1phhtcfK",
              },
              HumanReview = new() { Type = BetaAnthropicHumanReviewParamType.Disabled },
          },
          Betas = ["efs-2026-10-01"],
      }
  );

  var type = workspace.InferenceDataPrivacy?.SafeguardsStorage?.Type.Raw();
  Console.WriteLine($"safeguards_storage: {type}");
  ```

  ```go Go
  client := anthropic.NewClient()

  workspace, err := client.Beta.Organization.Workspaces.Update(
  	context.Background(),
  	"wrkspc_01AbCdEfGhJkLmNpQrStUvWx",
  	anthropic.BetaOrganizationWorkspaceUpdateParams{
  		InferenceDataPrivacy: anthropic.BetaInferenceDataPrivacyUpdateParam{
  			SafeguardsStorage: anthropic.BetaStorageMemberParamOfExternal("estrg_01SDCCSbTxrXDpWc1phhtcfK"),
  			HumanReview: anthropic.BetaAnthropicHumanReviewParam{
  				Type: anthropic.BetaAnthropicHumanReviewParamTypeDisabled,
  			},
  		},
  		Betas: []anthropic.AnthropicBeta{"efs-2026-10-01"},
  	},
  )
  if err != nil {
  	log.Fatal(err)
  }

  fmt.Printf("safeguards_storage: %s\n", workspace.InferenceDataPrivacy.SafeguardsStorage.Type)
  ```

  ```java Java
  import com.anthropic.models.beta.organization.workspaces.BetaAnthropicHumanReviewParam;
  import com.anthropic.models.beta.organization.workspaces.BetaInferenceDataPrivacyUpdateParam;
  import com.anthropic.models.beta.organization.workspaces.WorkspaceUpdateParams;

  void main() {
      AnthropicClient client = AnthropicOkHttpClient.fromEnv();

      var params = WorkspaceUpdateParams.builder()
          .inferenceDataPrivacy(BetaInferenceDataPrivacyUpdateParam.builder()
              .externalSafeguardsStorage("estrg_01SDCCSbTxrXDpWc1phhtcfK")
              .humanReview(BetaAnthropicHumanReviewParam.builder()
                  .type(BetaAnthropicHumanReviewParam.Type.DISABLED)
                  .build())
              .build())
          .addBeta("efs-2026-10-01")
          .build();
      var workspace = client.beta().organization().workspaces()
          .update("wrkspc_01AbCdEfGhJkLmNpQrStUvWx", params);

      IO.println("safeguards_storage: " + workspace.inferenceDataPrivacy()
          .flatMap(privacy -> privacy.safeguardsStorage())
          .map(storage -> storage.type().asString())
          .orElse(null));
  }
  ```

  ```php PHP
  $client = new Client();

  $workspace = $client->beta->organization->workspaces->update(
      workspaceID: 'wrkspc_01AbCdEfGhJkLmNpQrStUvWx',
      inferenceDataPrivacy: [
          'safeguardsStorage' => [
              'type' => 'external',
              'externalStorageID' => 'estrg_01SDCCSbTxrXDpWc1phhtcfK',
          ],
          'humanReview' => ['type' => 'disabled'],
      ],
      betas: ['efs-2026-10-01'],
  );

  echo "safeguards_storage: {$workspace->inferenceDataPrivacy?->safeguardsStorage?->type}\n";
  ```

  ```ruby Ruby
  client = Anthropic::Client.new

  workspace = client.beta.organization.workspaces.update(
    "wrkspc_01AbCdEfGhJkLmNpQrStUvWx",
    inference_data_privacy: {
      safeguards_storage: {
        type: :external,
        external_storage_id: "estrg_01SDCCSbTxrXDpWc1phhtcfK"
      },
      human_review: {
        type: :disabled
      }
    },
    betas: ["efs-2026-10-01"]
  )

  puts "safeguards_storage: #{workspace.inference_data_privacy&.safeguards_storage&.type}"
  ```

  ```rust Rust
  use anthropic::{
      Client,
      types::beta::{
          AnthropicBeta,
          organization::workspaces::{
              BetaAnthropicHumanReviewParam, BetaAnthropicHumanReviewParamType,
              BetaInferenceDataPrivacyUpdateParam, BetaStorageMemberParam, WorkspaceUpdateParams,
          },
      },
  };

  #[tokio::main]
  async fn main() -> anthropic::Result<()> {
      let client = Client::from_env()?;

      let storage = BetaStorageMemberParam::external("estrg_01SDCCSbTxrXDpWc1phhtcfK");
      let review = BetaAnthropicHumanReviewParam::new(BetaAnthropicHumanReviewParamType::Disabled);
      let privacy = BetaInferenceDataPrivacyUpdateParam::new()
          .safeguards_storage(storage)
          .human_review(review);
      let params = WorkspaceUpdateParams::new("wrkspc_01AbCdEfGhJkLmNpQrStUvWx")
          .inference_data_privacy(privacy)
          .add_beta(AnthropicBeta::Efs2026_10_01);
      let workspaces = client.beta().organization().workspaces();
      let workspace = workspaces.update(params).await?;

      if let Some(privacy) = workspace.inference_data_privacy
          && let Some(storage) = privacy.safeguards_storage
      {
          println!("safeguards_storage: {}", storage.kind());
      }
      Ok(())
  }
  ```
</CodeGroup>

Your bucket’s status becomes `active`. The example also sets `inference_data_privacy.human_review` to type `disabled`, because an attach alone doesn’t turn [Anthropic Human Review](https://platform.claude.com/docs/en/manage-claude/enterprise-frontier-safeguards/human-review-and-access-transparency#turn-off-anthropic-human-review) off.

To send Transcripts and Safety Cases to your bucket, also set `inference_data_privacy.transcripts_storage` to type `external` with the same `id` in the same request. This field is the Claude Console’s **Safety Case and Transcript storage**.

To create a workspace with your bucket already attached, send the same `inference_data_privacy` (java, php: `inferenceDataPrivacy`; csharp, go: `InferenceDataPrivacy`) settings in a [Create Workspace](https://platform.claude.com/docs/en/api/beta/organization/workspaces/create) request. The new workspace uses EFS, even if your organization has Legacy ZDR. If the request returns `workspace_created_incomplete`, the workspace exists, so don’t send the request again.

An attach doesn’t take effect right away, so [confirm that objects arrive](https://platform.claude.com/docs/en/manage-claude/enterprise-frontier-safeguards/external-storage#confirm-that-objects-arrive) before you send traffic that you need stored in your bucket.

If the request fails, check `error.details.error_code`. Unless the `message` lists changes that were saved, a request that fails with one of these codes changes nothing:

| Error code | What to do |
| ----- | ----- |
| `storage_verification_failed` | Do what `error.details.failed_checks` says. Contact your Anthropic account team before you register another bucket. |
| `human_review_on_with_external_storage` | Set `human_review` to type `disabled` in the same request. |
| `approval_required` | Get Anthropic’s approval to turn Anthropic Human Review off. See [Set up Enterprise Frontier Safeguards on Claude Platform](https://platform.claude.com/docs/en/manage-claude/enterprise-frontier-safeguards/setup-console#get-access). |
| `baa_confirmation_required` | Your organization has a Business Associate Agreement (BAA). [Turn on EFS in the Claude Console](https://platform.claude.com/docs/en/manage-claude/enterprise-frontier-safeguards/setup-console#turn-on-efs-for-a-workspace) and select the checkbox about protected health information. |
| `workspace_policy_violation` | Your organization’s policy refuses the request, for example because it requires Anthropic Human Review. [Change the policy](https://platform.claude.com/docs/en/manage-claude/enterprise-frontier-safeguards/setup-console#set-organization-defaults) first. |
| `storage_not_attachable` | Your bucket isn’t activated, or `external_storage_id` doesn’t name External Storage in your organization. [Activate your bucket](https://platform.claude.com/docs/en/manage-claude/enterprise-frontier-safeguards/external-storage#gcs-api-activate) or correct the ID, then send the request again. If the `message` gives another reason, contact your Anthropic account team. |
| `storage_profile_mismatch` | Your bucket and the workspace must have the same user profile, or both have none. Do what the `message` says. |

[Troubleshooting for the Admin API](https://platform.claude.com/docs/en/manage-claude/enterprise-frontier-safeguards/external-storage-manage#api-troubleshooting) covers `grant_required`, `workspace_created_incomplete`, and errors on `transcripts_storage`.

</Where>

<Where method="console" label="Claude Console">

Saving turns Anthropic Human Review off, which can take up to 2 hours. To check that your save worked, make sure that **Case review by** reads **My organization** in the workspace’s side panel on the [Workspaces](https://platform.claude.com/settings/workspaces) page. If it doesn’t read **My organization**, open the workspace on the [Data retention](https://platform.claude.com/data-controls/retention) page and click **Save** again, even if you’ve changed nothing. If you can’t, or **Case review by** still doesn’t read **My organization**, contact your Anthropic account team before you send real traffic.

</Where>

<Where method="api" label="Admin API">

Turning off Anthropic Human Review can take up to 2 hours. To check that it’s off, make sure that **Case review by** reads **My organization** in the workspace’s side panel on the [Workspaces](https://platform.claude.com/settings/workspaces) page. If it doesn’t, contact your Anthropic account team before you send real traffic.

</Where>

In your bucket, the files that [Safety Case files](https://platform.claude.com/docs/en/manage-claude/enterprise-frontier-safeguards/safety-case-files) describes go in the folder named after your Anthropic organization ID, such as `<organization ID>/review-cases/<id>.json` and `<organization ID>/review-responses/<case_id>.json`.

To review Safety Cases in your bucket, your team needs to list and read the files under `transcripts/`, `review-cases/`, `review-summaries/`, `review-notices/`, and `review-responses/` in your organization’s folder. To respond, your team also needs to create files under `review-responses/`. The setup file doesn’t give your team this access, so grant it yourself in Google Cloud IAM. Limit read access to these folders, and limit create access to `review-responses/`.

### Confirm that objects arrive

Before the workspace carries traffic that you need stored in your bucket, confirm that new objects arrive. Then, wait 10 more minutes, because Anthropic’s servers don’t all pick up the change at once. Until then, send only test requests, because the workspace’s Sealed Safety Data might go to Anthropic-managed storage. <Where cloud="claude" label="Claude Platform">One exception is an existing workspace on [Legacy Zero Data Retention (ZDR)](https://platform.claude.com/docs/en/manage-claude/enterprise-frontier-safeguards/faq#glossary) that gets its first bucket. Until the change takes effect, Anthropic retains no more of that workspace’s data than on Legacy ZDR.</Where> If another workspace already sends data to this bucket, new objects don’t show that this change took effect, so ask your Anthropic account team before you send real traffic.

Send test requests with no sensitive data to that workspace. <Where cloud="claude" label="Claude Platform">Use a credential for that workspace. If Messages API requests to the workspace return a 503 error with the code `storage_not_ready`, try again in a minute.</Where> Then, list `slab/` with your apply command’s `bucket_name` and `organization_id`:

```bash
gcloud storage ls gs://acme-claude-retention/8a3f2c1e-5b7d-4e9a-a1c6-2f4e8d0b7c35/safeguards-data/slab/
```

The **Active** status can show before objects arrive, so don’t rely on it. If the command still stops with “One or more URLs matched no objects.”, contact your Anthropic account team. Objects under `slab/` show that Sealed Safety Data arrives. They don’t show that Transcripts or Safety Cases arrive.

<Where method="api" label="Admin API">

### Check your bucket’s status

Get your bucket’s External Storage to see its status:

<CodeGroup>
  ```bash cURL
  curl https://api.anthropic.com/v1/organizations/external_storage/estrg_01SDCCSbTxrXDpWc1phhtcfK \
    -H "authorization: Bearer $ANTHROPIC_AUTH_TOKEN" \
    -H "anthropic-version: 2026-10-21" \
    -H "anthropic-beta: efs-2026-10-01"
  ```

  ```bash CLI
  ant beta:organization:external-storage retrieve \
    --external-storage-id estrg_01SDCCSbTxrXDpWc1phhtcfK
  ```

  ```python Python
  client = anthropic.Anthropic()

  storage = client.beta.organization.external_storage.retrieve(
      "estrg_01SDCCSbTxrXDpWc1phhtcfK"
  )

  print(f"status: {storage.status.type}")
  ```

  ```typescript TypeScript
  const client = new Anthropic();

  const storage = await client.beta.organization.externalStorage.retrieve(
    "estrg_01SDCCSbTxrXDpWc1phhtcfK"
  );

  console.log(`status: ${storage.status.type}`);
  ```

  ```csharp C#
  AnthropicClient client = new();

  var storage = await client.Beta.Organization.ExternalStorage.Retrieve(
      "estrg_01SDCCSbTxrXDpWc1phhtcfK"
  );

  Console.WriteLine($"status: {storage.Status.Type.Raw()}");
  ```

  ```go Go
  client := anthropic.NewClient()

  storage, err := client.Beta.Organization.ExternalStorage.Get(
  	context.Background(),
  	"estrg_01SDCCSbTxrXDpWc1phhtcfK",
  	anthropic.BetaOrganizationExternalStorageGetParams{},
  )
  if err != nil {
  	log.Fatal(err)
  }

  fmt.Printf("status: %s\n", storage.Status.Type)
  ```

  ```java Java
  AnthropicClient client = AnthropicOkHttpClient.fromEnv();

  var storage = client.beta().organization().externalStorage()
      .retrieve("estrg_01SDCCSbTxrXDpWc1phhtcfK");

  IO.println("status: " + storage.status().type());
  ```

  ```php PHP
  $client = new Client();

  $storage = $client->beta->organization->externalStorage->retrieve(
      externalStorageID: 'estrg_01SDCCSbTxrXDpWc1phhtcfK',
  );

  echo "status: {$storage->status->type}\n";
  ```

  ```ruby Ruby
  client = Anthropic::Client.new

  storage = client.beta.organization.external_storage.retrieve("estrg_01SDCCSbTxrXDpWc1phhtcfK")

  puts "status: #{storage.status.type}"
  ```

  ```rust Rust
  let client = Client::from_env()?;

  let external_storage = client.beta().organization().external_storage();
  let storage = external_storage
      .retrieve("estrg_01SDCCSbTxrXDpWc1phhtcfK")
      .await?;

  println!("status: {}", storage.status.kind());
  ```
</CodeGroup>

To list all your buckets, call `GET /v1/organizations/external_storage`. Results come newest first, 20 per page, or up to 1,000 per page if you pass `?limit=`. To get the next page, pass the response’s `next_page` as `?page=`.

Each value of `status.type` matches a status that the Claude Console shows under **Storage destinations**:

| API status | Console status | Meaning |
| ----- | ----- | ----- |
| `pending_configuration` | Needs setup | Registered, not yet activated. |
| `available` | Ready | Activated, and no workspace uses it. |
| `active` | Active | At least one workspace is set to use it. |
| `draining` | Draining | No workspace uses it now, but at least one did before. Keep your bucket and Anthropic’s access to it, as [Stop using your bucket](https://platform.claude.com/docs/en/manage-claude/enterprise-frontier-safeguards/external-storage#gcs-stop-using-your-bucket) describes. |

For `available` and `active`, `status.healthy` says whether your bucket passed its latest check, and `false` shows as **Failed last check** in the Claude Console. `healthy` can stay `true` after your bucket stops working, so watch for new objects under `slab/`, as the next section says.

</Where>

### If your bucket stops working

To avoid losing data, restore a bucket that stops working as soon as you can. If a write to your bucket fails, Anthropic retries it. Restore your bucket within about 46 hours of the request and keep each workspace on it, or you can lose that data. Anthropic stops retrying by about 72 hours after the request, then deletes the data. Nobody can recover that data, and it doesn’t go to Anthropic-managed storage.

To notice a failure, watch for new objects under `slab/`. Don’t rely on an email or on the bucket’s status to warn you. If you notice a failure, tell your Anthropic account team as soon as you can.

To restore your bucket, do what fits the change:

* **Grants or settings:** Apply again with the same values. Check that the plan destroys nothing.
* **A deleted custom role:** Run `gcloud iam roles undelete` within 7 days. An apply doesn’t restore it.
* **A disabled key version:** Run `gcloud kms keys versions enable`, after `restore` if it’s scheduled for destruction.
* **Anything else:** Contact your Anthropic account team.

## Stop using your bucket

To stop using your bucket, follow these steps in order, or you can lose data. <Where cloud="gcp" label="Claude Models on Google Cloud (Anthropic managed)">Follow them before you cancel your subscription or delete your project. Neither action takes a workspace off the bucket.</Where>

Before you change or remove a workspace’s bucket, [respond to its open Safety Cases](https://platform.claude.com/docs/en/manage-claude/enterprise-frontier-safeguards/flagged-cases#respond-to-a-case) and [wait until they close](https://platform.claude.com/docs/en/manage-claude/enterprise-frontier-safeguards/flagged-cases#after-you-respond). If you change or remove the bucket first, Anthropic might not read your response file.

<Warning title="Keep the setup file with its state">
  Without the file, Terraform plans to destroy everything still in the state, and `prevent_destroy` no longer stops it.
</Warning>

<Where method="console" label="Claude Console">

1. Take every workspace off the bucket. On each workspace’s [Data retention](https://platform.claude.com/data-controls/retention) page, select another bucket under **Sealed Safety Data storage**. Or, select the **Anthropic managed** card or, if listed, the **Legacy ZDR** card. Talk to your Anthropic account team before you select another bucket. If **Safety Case and Transcript storage** still shows this bucket, change that setting too. Then, save.

   * **If you can’t select the Anthropic managed card,** first change your organization’s [policy for new workspaces](https://platform.claude.com/docs/en/manage-claude/enterprise-frontier-safeguards/setup-console#set-organization-defaults).
   * The FAQ’s [Glossary](https://platform.claude.com/docs/en/manage-claude/enterprise-frontier-safeguards/faq#glossary) describes each card. Either card takes the workspace off EFS, and the **Anthropic managed** card can [turn Anthropic Human Review back on](https://platform.claude.com/docs/en/manage-claude/enterprise-frontier-safeguards/human-review-and-access-transparency#turn-off-anthropic-human-review). <Where cloud="claude" label="Claude Platform">To use EFS again after **Legacy ZDR**, see [Turn on EFS for a workspace](https://platform.claude.com/docs/en/manage-claude/enterprise-frontier-safeguards/setup-console#turn-on-efs-for-a-workspace).</Where> <Where cloud="gcp" label="Claude Models on Google Cloud (Anthropic managed)">To use EFS again after **Legacy ZDR**, create a new workspace on the **Enterprise Frontier Safeguards** card.</Where>

</Where>

<Where method="api" label="Admin API">

1. Detach your bucket from each workspace.

   If [your organization’s policy](https://platform.claude.com/docs/en/manage-claude/enterprise-frontier-safeguards/setup-console#set-organization-defaults) requires customer-owned storage or requires Anthropic Human Review to be off, change the policy first. Otherwise, the detach can return `workspace_policy_violation`.

   Set each storage field that names your bucket to type `internal`: `safeguards_storage`, `transcripts_storage`, or both in one request. The example sets only `safeguards_storage`, so if `transcripts_storage` also names your bucket, add it to the request. With `safeguards_storage` on `internal`, the workspace leaves Enterprise Frontier Safeguards. Once the change takes effect, its new Sealed Safety Data goes to Anthropic-managed storage, unless the workspace returns to Legacy ZDR. With both fields on `internal`, your bucket receives no more Transcripts or Safety Case files from that workspace.

   The example also sets `human_review` to type `enabled`, because Anthropic can refuse a detach that leaves [Anthropic Human Review](https://platform.claude.com/docs/en/manage-claude/enterprise-frontier-safeguards/human-review-and-access-transparency#turn-off-anthropic-human-review) off:

   <CodeGroup>
     ```bash cURL
     curl https://api.anthropic.com/v1/organizations/workspaces/wrkspc_01AbCdEfGhJkLmNpQrStUvWx \
       -H "authorization: Bearer $ANTHROPIC_AUTH_TOKEN" \
       -H "anthropic-version: 2026-10-21" \
       -H "anthropic-beta: efs-2026-10-01" \
       -H "content-type: application/json" \
       -d '{
         "inference_data_privacy": {
           "safeguards_storage": {
             "type": "internal"
           },
           "human_review": {
             "type": "enabled"
           }
         }
       }'
     ```

     ```bash CLI
     ant beta:organization:workspaces update \
       --workspace-id wrkspc_01AbCdEfGhJkLmNpQrStUvWx \
       --beta efs-2026-10-01 <<YAML
     inference_data_privacy:
       safeguards_storage:
         type: internal
       human_review:
         type: enabled
     YAML
     ```

     ```python Python
     client = anthropic.Anthropic()

     workspace = client.beta.organization.workspaces.update(
         "wrkspc_01AbCdEfGhJkLmNpQrStUvWx",
         inference_data_privacy={
             "safeguards_storage": {"type": "internal"},
             "human_review": {"type": "enabled"},
         },
         betas=["efs-2026-10-01"],
     )

     privacy = workspace.inference_data_privacy
     if privacy and privacy.safeguards_storage:
         print(f"safeguards_storage: {privacy.safeguards_storage.type}")
     ```

     ```typescript TypeScript
     const client = new Anthropic();

     const workspace = await client.beta.organization.workspaces.update(
       "wrkspc_01AbCdEfGhJkLmNpQrStUvWx",
       {
         inference_data_privacy: {
           safeguards_storage: { type: "internal" },
           human_review: { type: "enabled" }
         },
         betas: ["efs-2026-10-01"]
       }
     );

     const type = workspace.inference_data_privacy?.safeguards_storage?.type;
     console.log(`safeguards_storage: ${type}`);
     ```

     ```csharp C#
     using Anthropic.Models.Beta.Organization.Workspaces;

     AnthropicClient client = new();

     var workspace = await client.Beta.Organization.Workspaces.Update(
         "wrkspc_01AbCdEfGhJkLmNpQrStUvWx",
         new()
         {
             InferenceDataPrivacy = new()
             {
                 SafeguardsStorage = new BetaInternalStorageParam(),
                 HumanReview = new() { Type = BetaAnthropicHumanReviewParamType.Enabled },
             },
             Betas = ["efs-2026-10-01"],
         }
     );

     var type = workspace.InferenceDataPrivacy?.SafeguardsStorage?.Type.Raw();
     Console.WriteLine($"safeguards_storage: {type}");
     ```

     ```go Go
     client := anthropic.NewClient()

     internal := anthropic.NewBetaInternalStorageParam()
     workspace, err := client.Beta.Organization.Workspaces.Update(
     	context.Background(),
     	"wrkspc_01AbCdEfGhJkLmNpQrStUvWx",
     	anthropic.BetaOrganizationWorkspaceUpdateParams{
     		InferenceDataPrivacy: anthropic.BetaInferenceDataPrivacyUpdateParam{
     			SafeguardsStorage: anthropic.BetaStorageMemberParamUnion{OfInternal: &internal},
     			HumanReview: anthropic.BetaAnthropicHumanReviewParam{
     				Type: anthropic.BetaAnthropicHumanReviewParamTypeEnabled,
     			},
     		},
     		Betas: []anthropic.AnthropicBeta{"efs-2026-10-01"},
     	},
     )
     if err != nil {
     	log.Fatal(err)
     }

     fmt.Printf("safeguards_storage: %s\n", workspace.InferenceDataPrivacy.SafeguardsStorage.Type)
     ```

     ```java Java
     import com.anthropic.models.beta.organization.workspaces.BetaAnthropicHumanReviewParam;
     import com.anthropic.models.beta.organization.workspaces.BetaInferenceDataPrivacyUpdateParam;
     import com.anthropic.models.beta.organization.workspaces.BetaInternalStorageParam;
     import com.anthropic.models.beta.organization.workspaces.WorkspaceUpdateParams;

     void main() {
         AnthropicClient client = AnthropicOkHttpClient.fromEnv();

         var params = WorkspaceUpdateParams.builder()
             .inferenceDataPrivacy(BetaInferenceDataPrivacyUpdateParam.builder()
                 .safeguardsStorage(BetaInternalStorageParam.builder().build())
                 .humanReview(BetaAnthropicHumanReviewParam.builder()
                     .type(BetaAnthropicHumanReviewParam.Type.ENABLED)
                     .build())
                 .build())
             .addBeta("efs-2026-10-01")
             .build();
         var workspace = client.beta().organization().workspaces()
             .update("wrkspc_01AbCdEfGhJkLmNpQrStUvWx", params);

         IO.println("safeguards_storage: " + workspace.inferenceDataPrivacy()
             .flatMap(privacy -> privacy.safeguardsStorage())
             .map(storage -> storage.type().asString())
             .orElse(null));
     }
     ```

     ```php PHP
     $client = new Client();

     $workspace = $client->beta->organization->workspaces->update(
         workspaceID: 'wrkspc_01AbCdEfGhJkLmNpQrStUvWx',
         inferenceDataPrivacy: [
             'safeguardsStorage' => ['type' => 'internal'],
             'humanReview' => ['type' => 'enabled'],
         ],
         betas: ['efs-2026-10-01'],
     );

     echo "safeguards_storage: {$workspace->inferenceDataPrivacy?->safeguardsStorage?->type}\n";
     ```

     ```ruby Ruby
     client = Anthropic::Client.new

     workspace = client.beta.organization.workspaces.update(
       "wrkspc_01AbCdEfGhJkLmNpQrStUvWx",
       inference_data_privacy: {
         safeguards_storage: {
           type: :internal
         },
         human_review: {
           type: :enabled
         }
       },
       betas: ["efs-2026-10-01"]
     )

     puts "safeguards_storage: #{workspace.inference_data_privacy&.safeguards_storage&.type}"
     ```

     ```rust Rust
     use anthropic::{
         Client,
         types::beta::{
             AnthropicBeta,
             organization::workspaces::{
                 BetaAnthropicHumanReviewParam, BetaAnthropicHumanReviewParamType,
                 BetaInferenceDataPrivacyUpdateParam, BetaStorageMemberParam, WorkspaceUpdateParams,
             },
         },
     };

     #[tokio::main]
     async fn main() -> anthropic::Result<()> {
         let client = Client::from_env()?;

         let storage = BetaStorageMemberParam::internal();
         let review = BetaAnthropicHumanReviewParam::new(BetaAnthropicHumanReviewParamType::Enabled);
         let privacy = BetaInferenceDataPrivacyUpdateParam::new()
             .safeguards_storage(storage)
             .human_review(review);
         let params = WorkspaceUpdateParams::new("wrkspc_01AbCdEfGhJkLmNpQrStUvWx")
             .inference_data_privacy(privacy)
             .add_beta(AnthropicBeta::Efs2026_10_01);
         let workspaces = client.beta().organization().workspaces();
         let workspace = workspaces.update(params).await?;

         if let Some(privacy) = workspace.inference_data_privacy
             && let Some(storage) = privacy.safeguards_storage
         {
             println!("safeguards_storage: {}", storage.kind());
         }
         Ok(())
     }
     ```
   </CodeGroup>

   After the last detach, your bucket’s status becomes `draining`.

</Where>

2. Send test requests with no sensitive data from each workspace and run the [list command](https://platform.claude.com/docs/en/manage-claude/enterprise-frontier-safeguards/external-storage#confirm-that-objects-arrive) with `--recursive --long` until no new objects arrive. The **Draining** status can show early and has no end date, so don’t rely on it.
3. Stop any pipeline from applying the file, because a `terraform apply` creates Anthropic’s grants again. Then, talk to your Anthropic account team and wait for their answer. Anthropic still needs its access after it stops writing, to read what’s stored and to delete what has expired. Once the team confirms that Anthropic has stopped using the bucket, remove only Anthropic’s grants with your last apply’s values:

```bash
terraform destroy \
  -target=google_storage_bucket_iam_member.object \
  -target=google_storage_bucket_iam_member.list \
  -target=google_storage_bucket_iam_member.bucket \
  -target=google_storage_bucket_iam_member.review_object \
  -target=google_storage_bucket_iam_member.review_bucket \
  -var "project_id=acme-claude-storage" \
  -var "project_number=123456789012" \
  -var "organization_id=8a3f2c1e-5b7d-4e9a-a1c6-2f4e8d0b7c35" \
  -var "bucket_name=acme-claude-retention" \
  -var "region=us-east5"
```

The plan must add and change nothing, and destroy only `google_storage_bucket_iam_member` resources. Disabling the key doesn’t end Anthropic’s access, because the accounts can still list and delete.

</Where>
