---
title: Customer eligibility rules for Enterprise Frontier Safeguards
url: https://platform.claude.com/docs/en/manage-claude/enterprise-frontier-safeguards/platforms-eligibility-rules
description: How written criteria and your mark work, and how to serve customers who don't get Enterprise Frontier Safeguards.
---

Not every customer can get [Enterprise Frontier Safeguards (EFS)](https://platform.claude.com/docs/en/manage-claude/enterprise-frontier-safeguards/platforms) through you. When you [onboard a customer](https://platform.claude.com/docs/en/manage-claude/enterprise-frontier-safeguards/platforms-onboard), these rules set how you establish their eligibility and how you serve them without EFS.

## Criteria that Anthropic approved in writing

If Anthropic approved your eligibility criteria in writing, apply them to the customer first. Record the criteria, the date, and the result. If the customer meets them and has a [direct agreement with you](https://platform.claude.com/docs/en/manage-claude/enterprise-frontier-safeguards/platforms-onboard#check-eligibility), [mark the customer as eligible](https://platform.claude.com/docs/en/manage-claude/enterprise-frontier-safeguards/platforms-onboard#mark-eligible) without the list. If they don’t meet the criteria, also check Anthropic’s [eligibility list](https://platform.claude.com/docs/en/manage-claude/enterprise-frontier-safeguards/platforms-onboard#check-eligibility).

## Your mark and verification links

For a customer you marked, Anthropic accepts your mark in place of its own verification. On Claude Platform, you don’t create or send that customer a verification link for EFS. You also don’t need the [Verification Portal](https://portal.anthropic.com) link that the Claude Console might display when you add or mark a user profile.

## Customers who apply to Anthropic

If Anthropic told you that your customers apply directly, you don’t get the eligibility list or mark customers. On this path, each customer must hold their own bucket and key. Each customer also reviews their own Safety Cases.

For the steps, see [Onboard a customer who applies to Anthropic](https://platform.claude.com/docs/en/manage-claude/enterprise-frontier-safeguards/platforms-onboard#customers-who-apply).

## One request that creates and marks

To create and mark a [user profile](https://platform.claude.com/docs/en/manage-claude/enterprise-frontier-safeguards/platforms#how-it-works) at once, add two things to the [create request](https://platform.claude.com/docs/en/manage-claude/user-profiles/attribute-requests#send-the-create-request):

* The `platform-efs-attestation-2026-11-05` beta
* The `policy_attestations` (java, php: `policyAttestations`; csharp, go: `PolicyAttestations`) from [Mark each eligible end customer](https://platform.claude.com/docs/en/manage-claude/user-profiles/check-eligibility#mark-each-eligible-end-customer)

Both are the same for EFS as for zero data retention (ZDR). In the SDK and the CLI, call the beta create method and pass the beta.

## Customers without EFS

For a customer who isn’t eligible or gets neither EFS nor ZDR from you, create a user profile if they have none, but don’t mark it. Their requests carry its ID and go through the [workspace without EFS](https://platform.claude.com/docs/en/manage-claude/enterprise-frontier-safeguards/platforms-set-up#workspace-without-efs).

<Warning>
  If [Access Transparency](https://platform.claude.com/docs/en/manage-claude/access-transparency) is on for the workspace without EFS or your whole organization, Anthropic can refuse these requests, because the user profile isn’t approved. Before you send them, ask your Anthropic account team how to serve these customers.
</Warning>

Never use the workspace with EFS on, because EFS applies to every request there and your bucket holds its safety data. For a customer who’s already on EFS, follow [Move a customer’s traffic off EFS](https://platform.claude.com/docs/en/manage-claude/enterprise-frontier-safeguards/platforms-offboard#move-off-efs).

## Customers who get ZDR instead of EFS

ZDR uses the same mark as EFS, but it has its own terms and workspace. To set them up and mark an eligible customer, follow [Check which end customers are eligible](https://platform.claude.com/docs/en/manage-claude/user-profiles/check-eligibility). If your customers apply to Anthropic directly, follow [Let end customers apply for zero data retention](https://platform.claude.com/docs/en/manage-claude/user-profiles/end-customer-applications) instead.

Anthropic can decline or withdraw ZDR for a customer you marked, and the workspace for ZDR traffic might still serve them with no error. Because the mark is shared, their status is in `programs.efs.status` (csharp, go: `Programs.Efs.Status`). [Track the status on a schedule](https://platform.claude.com/docs/en/manage-claude/enterprise-frontier-safeguards/platforms-manage-customers#respond-to-status-changes), and act on these results:

| Status | What to do |
| ----- | ----- |
| `rejected` | Stop ZDR, [remove their mark](https://platform.claude.com/docs/en/manage-claude/user-profiles/check-eligibility#remove-a-mark), and treat them as a [customer without EFS](https://platform.claude.com/docs/en/manage-claude/enterprise-frontier-safeguards/platforms-eligibility-rules#customers-without-efs). |
| `active`, but the [`data_retention_exemption` feature](https://platform.claude.com/docs/en/manage-claude/enterprise-frontier-safeguards/platforms-status-fields-and-events#programs-field) stays `inactive` for more than a few minutes | Stop ZDR.<br />Keep the mark, because removing it ends their EFS approval. |
| `pending` after it was `active` | Stop ZDR. |

To stop ZDR, move their requests for models under your ZDR terms to [30-day retention](https://platform.claude.com/docs/en/manage-claude/user-profiles/check-eligibility#separate-eligible-traffic). The status doesn’t show every refusal, so do the same whenever Anthropic tells you to.

## Customers who serve Claude to their own customers

If a customer serves Claude to their own customers, the [onboarding steps](https://platform.claude.com/docs/en/manage-claude/enterprise-frontier-safeguards/platforms-onboard) can give EFS only to that customer’s internal use. If they’re eligible and want it, have them tell you which requests are internal. To ask about EFS for their own customers, contact your Anthropic account team.

Use two user profiles for this customer, and record which is which:

* **Internal use:** Send these requests through a workspace with EFS on, with a user profile that the onboarding steps set up for this use only.
* **Their own customers:** Send these requests through the workspace without EFS, with the other user profile. Treat those customers together as one [customer without EFS](https://platform.claude.com/docs/en/manage-claude/enterprise-frontier-safeguards/platforms-eligibility-rules#customers-without-efs).

## Reference

<CardGroup cols={2}>
  <Card title="Workspace and platform rules" icon="sitemap" href="https://platform.claude.com/docs/en/manage-claude/enterprise-frontier-safeguards/platforms-workspace-rules">
    Credentials, Access Transparency, and other platforms.
  </Card>

  <Card title="Status fields and events" icon="book" href="https://platform.claude.com/docs/en/manage-claude/enterprise-frontier-safeguards/platforms-status-fields-and-events">
    Status values, features, and the change event.
  </Card>
</CardGroup>

## Related topics

<CardGroup cols={2}>
  <Card title="Onboard a customer" icon="check" href="https://platform.claude.com/docs/en/manage-claude/enterprise-frontier-safeguards/platforms-onboard">
    Get a customer’s user profile approved.
  </Card>

  <Card title="End EFS for a customer" icon="lock" href="https://platform.claude.com/docs/en/manage-claude/enterprise-frontier-safeguards/platforms-offboard">
    Move traffic, remove the mark, or delete the user profile.
  </Card>
</CardGroup>