---
title: End Enterprise Frontier Safeguards for a customer
url: https://platform.claude.com/docs/en/manage-claude/enterprise-frontier-safeguards/platforms-offboard
description: Move a customer's traffic, end Enterprise Frontier Safeguards for them, or delete their user profile.
---

To end [Enterprise Frontier Safeguards (EFS)](https://platform.claude.com/docs/en/manage-claude/enterprise-frontier-safeguards/platforms) for a customer, move their traffic off EFS. Then, unless you’ll serve them with zero data retention (ZDR), remove the [eligibility mark](https://platform.claude.com/docs/en/manage-claude/enterprise-frontier-safeguards/platforms-onboard#mark-eligible) from their [user profile](https://platform.claude.com/docs/en/manage-claude/enterprise-frontier-safeguards/platforms#how-it-works). Deleting the user profile also removes the mark.

## Move a customer’s traffic off EFS

The [workspace without EFS](https://platform.claude.com/docs/en/manage-claude/enterprise-frontier-safeguards/platforms-set-up#workspace-without-efs) doesn’t use a customer’s own bucket or key. It applies its own storage, retention, and [Anthropic Human Review](https://platform.claude.com/docs/en/manage-claude/enterprise-frontier-safeguards/human-review-and-access-transparency#turn-off-anthropic-human-review) settings. For a customer with a [customer-held bucket](https://platform.claude.com/docs/en/manage-claude/enterprise-frontier-safeguards/platforms#choose-who-holds-keys-and-buckets), that bucket and any key stay attached to their [linked workspace](https://platform.claude.com/docs/en/manage-claude/enterprise-frontier-safeguards/platforms-customer-bucket-set-up#link-a-workspace).

These steps move a customer’s traffic:

<Steps>
  <Step title="Check for refusals">
    Check [how to serve customers without EFS](https://platform.claude.com/docs/en/manage-claude/enterprise-frontier-safeguards/platforms-eligibility-rules#customers-without-efs). The workspace without EFS can also refuse their requests once their approval ends.
  </Step>

  <Step title="Ask the customer">
    If the customer holds their own bucket, ask them before you move their traffic.
  </Step>

  <Step title="Move the requests">
    Send their requests through the workspace without EFS, and keep sending their user profile ID. For a customer moving to ZDR, use the [workspace for ZDR traffic](https://platform.claude.com/docs/en/manage-claude/user-profiles/check-eligibility#separate-eligible-traffic) unless the [rules for stopping ZDR](https://platform.claude.com/docs/en/manage-claude/enterprise-frontier-safeguards/platforms-eligibility-rules#customers-with-zdr) apply.
  </Step>
</Steps>

## Remove the mark and keep the user profile

The same mark covers ZDR. If you’ll serve the customer with ZDR, keep the mark and only [move their traffic off EFS](https://platform.claude.com/docs/en/manage-claude/enterprise-frontier-safeguards/platforms-offboard#move-off-efs).

For any other customer, these steps end EFS:

<Steps>
  <Step title="Move the traffic">
    Follow [Move a customer’s traffic off EFS](https://platform.claude.com/docs/en/manage-claude/enterprise-frontier-safeguards/platforms-offboard#move-off-efs).
  </Step>

  <Step title="Remove the mark">
    Turn off **EFS eligible** on their user profile in the Claude Console, or [remove the mark with the API](https://platform.claude.com/docs/en/manage-claude/user-profiles/check-eligibility#remove-a-mark). That section is written for ZDR, but the EFS request is the same.
  </Step>

  <Step title="Check the status">
    Retrieve their user profile. `programs.efs` (csharp, go: `Programs.Efs`) usually becomes `null` (python, rust: `None`; ruby: `nil`; java: `Optional.empty()`) within seconds. If it still has a value after 10 minutes, some features might still be in effect, so contact your Anthropic account team.

    If Anthropic approved [the customer’s own application](https://platform.claude.com/docs/en/manage-claude/enterprise-frontier-safeguards/platforms-eligibility-rules#customers-who-apply) too, `programs.efs` (csharp, go: `Programs.Efs`) can keep or regain its value, because removing your mark doesn’t end that approval. In that case, moving the traffic is what ends EFS through you.
  </Step>
</Steps>

## Delete a customer’s user profile

The API refuses to [delete a user profile](https://platform.claude.com/docs/en/manage-claude/user-profiles/manage-profiles#delete-a-profile) until you archive every [workspace linked to the user profile](https://platform.claude.com/docs/en/manage-claude/enterprise-frontier-safeguards/platforms-customer-bucket-set-up#link-a-workspace).

If you still serve the customer, their user profile shouldn’t change. If you need to replace it, stay within the [limit on changes](https://platform.claude.com/docs/en/manage-claude/enterprise-frontier-safeguards/platforms-onboard#mark-eligible). Deleting removes the mark, so first move a customer who keeps ZDR to a new, approved user profile.

<Warning>
  Archiving can’t be undone. It stops requests, though not always at once. It doesn’t delete the workspace’s files or message batch results, and afterward you can’t download or delete them.
</Warning>

These steps delete a user profile that has a linked workspace:

<Steps>
  <Step title="Stop requests and close Safety Cases">
    Stop every request that carries the user profile ID. Then, have the customer [respond to open Safety Cases](https://platform.claude.com/docs/en/manage-claude/enterprise-frontier-safeguards/flagged-cases#respond-to-a-case) and wait until they close. After the bucket is detached, Anthropic might not read a response.
  </Step>

  <Step title="Save or delete files">
    Download the files and results that you need, and delete those that you must erase.
  </Step>

  <Step title="Archive the workspaces">
    [Archive each linked workspace](https://platform.claude.com/docs/en/manage-claude/workspaces#archive-a-workspace), following the [steps for an attached user profile](https://platform.claude.com/docs/en/manage-claude/user-profiles/manage-profiles#if-the-user-profile-is-attached-to-a-workspace). Archiving detaches the workspace’s bucket.
  </Step>

  <Step title="Wait for the bucket">
    If a bucket was attached, wait 3 hours. The API refuses the delete until then.
  </Step>

  <Step title="Delete the user profile">
    Send the delete request.
  </Step>
</Steps>

Have the customer keep the bucket, any key, and Anthropic’s access to both, as [Change or stop using your bucket](https://platform.claude.com/docs/en/manage-claude/enterprise-frontier-safeguards/external-storage-manage?cloud=claude#change-or-stop-using-your-bucket) describes. Before they remove that access, talk to your Anthropic account team.

## Related topics

<CardGroup cols={3}>
  <Card title="Customer eligibility rules" icon="list" href="https://platform.claude.com/docs/en/manage-claude/enterprise-frontier-safeguards/platforms-eligibility-rules">
    Approved criteria, marks, and customers without EFS.
  </Card>

  <Card title="Manage customers" icon="sliders" href="https://platform.claude.com/docs/en/manage-claude/enterprise-frontier-safeguards/platforms-manage-customers">
    Approvals, Safety Cases, and failures.
  </Card>

  <Card title="Troubleshooting" icon="wrench" href="https://platform.claude.com/docs/en/manage-claude/enterprise-frontier-safeguards/platforms-troubleshooting">
    Refused changes, missing controls, and error codes.
  </Card>
</CardGroup>