---
title: Get Enterprise Frontier Safeguards for your internal organization
url: https://platform.claude.com/docs/en/manage-claude/enterprise-frontier-safeguards/platforms-internal-organization
description: If you serve Claude to your own customers, get Enterprise Frontier Safeguards for your own internal use of Claude.
---

What if your engineers and analysts use Claude daily, and your security lead wants their prompts under the same safeguards as your customers’? If you [offer Enterprise Frontier Safeguards (EFS) to your customers](https://platform.claude.com/docs/en/manage-claude/enterprise-frontier-safeguards/platforms), your internal organization is the separate organization for your staff’s use of Claude. It can get EFS under the same EFS terms.

If you don’t serve Claude to customers, follow [Set up Enterprise Frontier Safeguards on Claude Platform](https://platform.claude.com/docs/en/manage-claude/enterprise-frontier-safeguards/setup-console) instead. If your customers’ traffic runs on another platform, start from [EFS availability](https://platform.claude.com/docs/en/manage-claude/enterprise-frontier-safeguards/platforms#availability).

<Warning>
  Enterprise Frontier Safeguards is in beta. It’s available under your agreement with Anthropic, such as the Internal use only terms, the [Commercial Terms of Service](https://www.anthropic.com/legal/commercial-terms), and the [Service Specific Terms](https://www.anthropic.com/legal/service-specific-terms).
</Warning>

## Prerequisites

You must be an admin of the organization that carries your customers’ traffic and of every organization you link to it. If you’re an admin of only your internal organization, ask someone who is an admin of both organizations to link it, even if your customers already have EFS. Then, you can set up EFS yourself in the Claude Console.

## What can block EFS for your internal organization

On Claude Platform, accepting the terms gives access to EFS only to organizations that [don’t process protected health information (PHI)](https://platform.claude.com/docs/en/manage-claude/enterprise-frontier-safeguards/setup-console#phi). A Business Associate Agreement (BAA) with Anthropic doesn’t change that. With one, EFS is not currently available on Claude Models on Google Cloud (Google managed) or Amazon Bedrock.

If your company has both a Business Associate Agreement (BAA) with Anthropic and Legacy Zero Data Retention (ZDR), [use EFS in a new organization](https://platform.claude.com/docs/en/manage-claude/enterprise-frontier-safeguards/setup-console#baa). Don’t confirm that your current organization is free of PHI, either in the Verification Portal or through your account team.

Follow these rules to avoid blocking EFS or the link:

* **HIPAA readiness:** Keep [HIPAA readiness](https://platform.claude.com/docs/en/manage-claude/api-and-data-retention#hipaa-readiness) off for your internal organization. Once it’s on, you can’t turn it off, and the organization can’t get EFS.
* **Portal, terms, and ZDR:** Until your internal organization is linked, don’t use it to open the [Verification Portal](https://portal.anthropic.com) or accept terms, and don’t request zero data retention (ZDR) for it. Each can block the link.
* **Cyber Verification Program:** Linking can also rule out some [Cyber Verification Program](https://support.claude.com/en/articles/14604842) access levels. If you plan to apply for one, ask your Anthropic account team first.

## 1. Create or link your internal organization

<Warning>
  Whether you create your internal organization or link one, the link between the two organizations can’t be undone.
</Warning>

After you link them, only a person who is an admin of all the linked organizations can make changes in the portal.

The organization that carries your customers’ traffic might have [Legacy zero data retention (Legacy ZDR)](https://platform.claude.com/docs/en/manage-claude/enterprise-frontier-safeguards/faq#glossary) for the whole organization. If so, it’s copied to a new internal organization only if you accept the EFS terms before you create that organization.

Read [what getting access to EFS changes](https://platform.claude.com/docs/en/manage-claude/enterprise-frontier-safeguards/setup-console#what-getting-access-changes) and [Keep PHI out of EFS](https://platform.claude.com/docs/en/manage-claude/enterprise-frontier-safeguards/setup-console#phi). Then, in the portal, select the organization that carries your customers’ traffic, and follow the setup steps on the **Enterprise Frontier Safeguards** card under **Programs**.

## 2. Wait for any copy of Legacy ZDR

If the portal says it copies ZDR to the organization you create, wait until Legacy ZDR is on there. Requests that you send from it before then are retained. Your other organizations aren’t affected.

Until Legacy ZDR is on, don’t set up EFS or a [customer-managed key](https://platform.claude.com/docs/en/manage-claude/enterprise-frontier-safeguards/customer-managed-keys) there, or [turn off Anthropic Human Review](https://platform.claude.com/docs/en/manage-claude/enterprise-frontier-safeguards/human-review-and-access-transparency#turn-off-anthropic-human-review). Any of these stops the copy.

To check whether Legacy ZDR is on, switch to your internal organization in the Console and reload its [Data retention](https://platform.claude.com/data-controls/retention) page. Under **Policy for new workspaces**, **Legacy ZDR** replaces **Anthropic managed** once it’s on. If it doesn’t turn on, ask your Anthropic account team.

## 3. Set up EFS in your internal organization

[Set up EFS](https://platform.claude.com/docs/en/manage-claude/enterprise-frontier-safeguards/setup-console#plan-your-setup) in a new workspace in your internal organization. If the organization has no access to EFS, find your case under [Accept the terms](https://platform.claude.com/docs/en/manage-claude/enterprise-frontier-safeguards/setup-console#accept-the-terms-steps).

If you created your internal organization in the portal, it needs its own credits or a contract before it can send requests. If you also use [US-only inference](https://platform.claude.com/docs/en/manage-claude/data-residency#workspace-level-restrictions), check that each of its workspaces has that setting before you send requests.

## Verify

Follow [Check your setup](https://platform.claude.com/docs/en/manage-claude/enterprise-frontier-safeguards/setup-console#check-your-setup) in the EFS setup guide.

## Related topics

<CardGroup cols={2}>
  <Card title="Set up your organization" icon="settings" href="https://platform.claude.com/docs/en/manage-claude/enterprise-frontier-safeguards/platforms-set-up">
    Terms, bucket, and workspaces, once.
  </Card>

  <Card title="Troubleshooting" icon="wrench" href="https://platform.claude.com/docs/en/manage-claude/enterprise-frontier-safeguards/platforms-troubleshooting">
    Refused changes, missing controls, and error codes.
  </Card>
</CardGroup>