---
title: Manage customers on Enterprise Frontier Safeguards
url: https://platform.claude.com/docs/en/manage-claude/enterprise-frontier-safeguards/platforms-manage-customers
description: Track approvals, review Safety Cases, trace access records, and respond when a customer's key or bucket fails.
---

Anthropic can withdraw a customer’s approval for [Enterprise Frontier Safeguards (EFS)](https://platform.claude.com/docs/en/manage-claude/enterprise-frontier-safeguards/platforms), then refuse their requests in a workspace with EFS on. Regular checks after you [onboard a customer](https://platform.claude.com/docs/en/manage-claude/enterprise-frontier-safeguards/platforms-onboard) catch a change like that sooner than failed requests do.

## Track approval status

On a schedule, retrieve each customer’s [user profile](https://platform.claude.com/docs/en/manage-claude/enterprise-frontier-safeguards/platforms#how-it-works) and read `programs.efs` (csharp, go: `Programs.Efs`), as in [Wait for Anthropic’s approval](https://platform.claude.com/docs/en/manage-claude/enterprise-frontier-safeguards/platforms-onboard#check-status). [Status change events](https://platform.claude.com/docs/en/manage-claude/enterprise-frontier-safeguards/platforms-manage-customers#receive-status-change-events) let you check sooner but don’t cover every change, so keep the schedule.

| What you read | What to do |
| ----- | ----- |
| `programs.efs.status` (csharp, go: `Programs.Efs.Status`) is `rejected` | [Move the customer’s traffic off EFS](https://platform.claude.com/docs/en/manage-claude/enterprise-frontier-safeguards/platforms-offboard#move-off-efs). |
| `programs.efs` (csharp, go: `Programs.Efs`) is `null` (python, rust: `None`; ruby: `nil`; java: `Optional.empty()`) after you removed the [eligibility mark](https://platform.claude.com/docs/en/manage-claude/enterprise-frontier-safeguards/platforms-onboard#mark-eligible) | This is expected. |
| `programs.efs` (csharp, go: `Programs.Efs`) is `null` (python, rust: `None`; ruby: `nil`; java: `Optional.empty()`), and you didn’t remove the mark | Follow [A customer has no status](https://platform.claude.com/docs/en/manage-claude/enterprise-frontier-safeguards/platforms-troubleshooting#no-status). |
| A [feature you rely on](https://platform.claude.com/docs/en/manage-claude/enterprise-frontier-safeguards/platforms-status-fields-and-events#programs-field) is `inactive` | If you didn’t remove the mark, ask your Anthropic account team. |

For a customer who gets zero data retention (ZDR) instead of EFS, follow the [rules for stopping ZDR](https://platform.claude.com/docs/en/manage-claude/enterprise-frontier-safeguards/platforms-eligibility-rules#customers-with-zdr) in place of the `rejected` and `inactive` rows.

### Receive status change events

Organization webhooks are available only on Claude Platform, and an organization approved to offer EFS usually doesn’t need to request access to them. These steps get you an event when a customer’s status might have changed:

<Steps>
  <Step title="Subscribe to the event">
    Subscribe an organization webhook endpoint to **Program status updated** in the Claude Console, or list `user_profile.program_status_updated` in `enabled_events` (java, php: `enabledEvents`; csharp, go: `EnabledEvents`) with the API. For registering an endpoint, verifying signatures, and handling duplicate events, follow [Organization webhooks](https://platform.claude.com/docs/en/manage-claude/organization-webhooks).
  </Step>

  <Step title="Handle each event">
    On each event, retrieve the user profile that `data.user_profile_id` names, and act on its `programs.efs` (csharp, go: `Programs.Efs`) as in [Track approval status](https://platform.claude.com/docs/en/manage-claude/enterprise-frontier-safeguards/platforms-manage-customers#respond-to-status-changes). That status can be newer than the event. A 404 error on that request means the user profile was deleted.
  </Step>
</Steps>

The [status change event reference](https://platform.claude.com/docs/en/manage-claude/enterprise-frontier-safeguards/platforms-status-fields-and-events#status-change-events) lists the event’s fields and the changes it doesn’t report. If registering an endpoint returns a 403 or 404 error, follow the [webhook registration fixes](https://platform.claude.com/docs/en/manage-claude/enterprise-frontier-safeguards/platforms-troubleshooting#webhook-errors).

## Use the newest eligibility list

[Check for a new version](https://platform.claude.com/docs/en/manage-claude/user-profiles/check-eligibility#when-theres-a-new-version) of the [eligibility list](https://platform.claude.com/docs/en/manage-claude/enterprise-frontier-safeguards/platforms-onboard#check-eligibility), and use it for customers you haven’t marked yet.

A customer who was eligible when you first served them with EFS stays eligible, even if they come off the list, unless Anthropic tells you otherwise.

## Review your customers’ Safety Cases

When you [hold a customer’s bucket](https://platform.claude.com/docs/en/manage-claude/enterprise-frontier-safeguards/platforms#choose-who-holds-keys-and-buckets), your team follows [Review Safety Cases](https://platform.claude.com/docs/en/manage-claude/enterprise-frontier-safeguards/flagged-cases). To narrow your [poll for Safety Cases](https://platform.claude.com/docs/en/manage-claude/enterprise-frontier-safeguards/safety-cases-api#poll) to that customer, add their user profile ID as the `user_profile_id` (java: `userProfileId`; php: `userProfileID`; csharp, go: `UserProfileID`) query parameter. The filter can miss a Safety Case. To check, list without it and match `transcripts[].user_profile_id` (java: `transcripts[].userProfileId`; php: `transcripts[].userProfileID`; csharp, go: `Transcripts[].UserProfileID`).

To find a message’s customer, look up the message ID in your [log of message IDs](https://platform.claude.com/docs/en/manage-claude/enterprise-frontier-safeguards/platforms-onboard#name-the-customer).

<Warning>
  A Safety Case that names one customer’s user profile can list other customers’ messages too. Before you show it to that customer, keep only the messages you sent with their user profile.
</Warning>

A customer who holds their own bucket reviews their own Safety Cases, and you can’t respond to those. You’re still your customers’ contact for Safety Cases, and the [Enterprise Frontier Safeguards FAQ](https://platform.claude.com/docs/en/manage-claude/enterprise-frontier-safeguards/faq) doesn’t cover a company that gets EFS through you.

## Trace an Access Transparency record to a customer

Access Transparency records go to your [Compliance API Activity Feed](https://platform.claude.com/docs/en/manage-claude/compliance-activity-feed), not directly to your customers. [Check Access Transparency](https://platform.claude.com/docs/en/manage-claude/enterprise-frontier-safeguards/human-review-and-access-transparency#check-access-transparency) there.

To find a record’s customer, read its `user_profile_id`. If it has none, match its `resource_details.id`, the message ID, against your log. A record with neither field doesn’t name a customer.

On Claude Platform, there is currently no [Access Transparency](https://platform.claude.com/docs/en/manage-claude/access-transparency) record for safety data in a bucket, so your customers’ [Sealed Safety Data](https://platform.claude.com/docs/en/manage-claude/enterprise-frontier-safeguards/customer-owned-storage#what-is-stored) has none.

## Tell a customer when their key or bucket fails

When a key is revoked or disabled, or a bucket fails its [daily check](https://platform.claude.com/docs/en/manage-claude/enterprise-frontier-safeguards/external-storage-manage#bucket-health), Anthropic usually emails your organization, not your customer. Tell a customer who holds that key or bucket, so they can fix the failure in their cloud account. Don’t count on the email alone. Ask customers with their own bucket to check that new objects keep arriving.

On Claude Platform, you can also subscribe to [encryption key events](https://platform.claude.com/docs/en/manage-claude/organization-webhooks#encryption-key-events) and [customer-owned storage events](https://platform.claude.com/docs/en/manage-claude/organization-webhooks#customer-owned-storage-events). Recovery works as for any [failed key](https://platform.claude.com/docs/en/manage-claude/enterprise-frontier-safeguards/customer-managed-keys#if-your-key-stops-working) or [failed bucket](https://platform.claude.com/docs/en/manage-claude/enterprise-frontier-safeguards/external-storage-manage#if-your-bucket-stops-working).

## Reference

<CardGroup cols={2}>
  <Card title="Status fields and events" icon="book" href="https://platform.claude.com/docs/en/manage-claude/enterprise-frontier-safeguards/platforms-status-fields-and-events">
    Status values, features, and the change event.
  </Card>

  <Card title="Bucket lookup and setup files" icon="file" href="https://platform.claude.com/docs/en/manage-claude/enterprise-frontier-safeguards/platforms-customer-bucket-setup-files">
    Find buckets, reuse a linked workspace, and review the files.
  </Card>
</CardGroup>

## Related topics

<CardGroup cols={2}>
  <Card title="End EFS for a customer" icon="lock" href="https://platform.claude.com/docs/en/manage-claude/enterprise-frontier-safeguards/platforms-offboard">
    Move traffic, remove the mark, or delete the user profile.
  </Card>

  <Card title="Troubleshooting" icon="wrench" href="https://platform.claude.com/docs/en/manage-claude/enterprise-frontier-safeguards/platforms-troubleshooting">
    Refused changes, missing controls, and error codes.
  </Card>
</CardGroup>