---
title: Offer Enterprise Frontier Safeguards on Amazon Bedrock
url: https://platform.claude.com/docs/en/manage-claude/enterprise-frontier-safeguards/platforms-amazon-bedrock
description: Become an Enterprise Frontier Safeguards platform on Amazon Bedrock, onboard each end customer, send their requests, and review Safety Cases.
---

[Enterprise Frontier Safeguards (EFS)](https://www.anthropic.com/news/enterprise-frontier-safeguards) keeps retained prompts and responses in storage that the customer controls. This guide is for platforms: companies that serve Claude to their own customers (“end customers”) through Amazon Bedrock. The steps apply to [the models that EFS covers](https://platform.claude.com/docs/en/manage-claude/enterprise-frontier-safeguards/platforms#availability). For background, see [Offer Enterprise Frontier Safeguards to your customers](https://platform.claude.com/docs/en/manage-claude/enterprise-frontier-safeguards/platforms) and [what differs on Amazon Bedrock](https://platform.claude.com/docs/en/manage-claude/enterprise-frontier-safeguards/platforms-amazon-bedrock#differences).

Each end customer who uses EFS is isolated in their own Bedrock project in your AWS account. You link that project to a user profile, which identifies the end customer to Anthropic. That way, Anthropic can isolate an issue with one end customer from the others.

<Frame>
  ![Two end customers, each with their own user profile linked to their own Bedrock project in your AWS account](https://platform.claude.com/docs/images/efs-for-your-customers-amazon-bedrock.svg)

  Two end customers, A and B, are side by side. Each has their own user profile in your Anthropic organization, linked to their own Bedrock project in your AWS account. Enterprise Frontier Safeguards (EFS) is on for each project and off for the account.
</Frame>

## Prerequisites

You need the following:

* An AWS account for your customers’ traffic
* An AWS role whose permissions include `sts:GetWebIdentityToken` and `sts:TagGetWebIdentityToken`
* AWS CLI 2.42.0 or later
* An Anthropic organization, with the [`ant` CLI signed in](https://platform.claude.com/docs/en/cli-sdks-libraries/cli/authentication) as an Organization Admin
* Permission to apply as a platform, from your Anthropic and AWS account teams

Do not use EFS for traffic that includes protected health information (PHI), even if you have a Business Associate Agreement (BAA) with your cloud provider. If your company has a BAA with Anthropic, EFS is not currently available for your organization on this platform.

<Warning>
  Don’t use an AWS account that has EFS for your own traffic or one that has zero data retention. These steps turn off EFS and Enterprise Data Controls for the account, which could end its zero data retention too.
</Warning>

## 1. Become an EFS platform

### Apply

Turn on outbound identity federation in your AWS account, which lets AWS confirm to Anthropic that the account is yours:

```bash
aws iam enable-outbound-web-identity-federation
```

Then, start the application:

```bash
aws bedrock start-trusted-access-program-account-application \
  --program-identifier anthropic-efs-platform \
  --region us-east-1
```

Within an hour, open this link with the `applicationToken` from the response. Treat the link as a secret.

```text wrap
https://portal.anthropic.com/partner-login/aws#applicationToken=<application token>
```

The link opens the Verification Portal. After an AWS account is linked to an Anthropic organization there, you can’t unlink it yourself.

1. Sign in to the Anthropic organization that will hold your user profiles.
2. Link your AWS account and apply to be a platform.
3. [Accept the EFS terms](https://platform.claude.com/docs/en/manage-claude/enterprise-frontier-safeguards/platforms-set-up#sign-the-terms) for customer use, then return to this page.

### Wait for approval

Anthropic reviews your application. You’re approved when this returns the status `eligible`:

```bash
aws bedrock get-trusted-access-program \
  --program-identifier anthropic-efs-platform \
  --region us-east-1
```

### Turn off EFS and Enterprise Data Controls for the account

EFS should be on only for the projects of eligible end customers. Each end customer must be isolated in their own project, and you attest to each one’s eligibility separately. Turning on EFS for your whole account or AWS Organization defeats that isolation. It can also make requests that don’t name a linked project fail with a 400 error.

Turn off both EFS and [Enterprise Data Controls](https://platform.claude.com/docs/en/manage-claude/enterprise-frontier-safeguards/overview#enterprise-data-controls) so that your account doesn’t inherit them if your AWS Organization enrolls:

```bash
aws bedrock put-trusted-access-program-account-enrollment \
  --program-identifier anthropic-efs \
  --opt-in disabled \
  --region us-east-1

aws bedrock put-trusted-access-program-account-enrollment \
  --program-identifier anthropic-edc \
  --opt-in disabled \
  --region us-east-1
```

### Enroll as a platform

Enroll your AWS account in the platform program:

```bash
aws bedrock put-trusted-access-program-account-enrollment \
  --program-identifier anthropic-efs-platform \
  --opt-in enabled \
  --region us-east-1
```

## 2. Set up a bucket and key

For each [eligible end customer](https://platform.claude.com/docs/en/manage-claude/enterprise-frontier-safeguards/platforms-amazon-bedrock#check-eligibility), decide who holds the S3 bucket and KMS key. Whoever holds them also [reviews Safety Cases](https://platform.claude.com/docs/en/manage-claude/enterprise-frontier-safeguards/platforms-amazon-bedrock#review-safety-cases).

| End customer | Where their data is stored | Who reviews Safety Cases |
| ----- | ----- | ----- |
| Eligible, you hold the bucket and key | Your bucket | You |
| Eligible, they hold the bucket and key | Their bucket | The end customer |
| [Not eligible](https://platform.claude.com/docs/en/manage-claude/enterprise-frontier-safeguards/platforms-amazon-bedrock#without-efs) | Amazon’s storage | Amazon |

### Create the bucket and key

Whoever holds the bucket and key follows [AWS’s bucket and key instructions](https://docs.aws.amazon.com/bedrock/latest/userguide/anthropic-efs-enterprise-data-controls.html#efs-edc-setup) with these settings:

* **Account:** If you hold the bucket, use the AWS account that makes the requests. In any other account, your transcripts can leave out your system prompt and tool definitions.
* **Region:** Use the Region where you’ll create the end customer’s project.
* **Policies:** Set `aws:SourceAccount` in the bucket and key policies to your platform’s AWS account ID, not the end customer’s.
* **Notifications:** Set up S3 event notifications for `review-cases/` and `review-notices/` so that no Safety Case goes unnoticed.

Don’t set either of the following. AWS accepts such a bucket, but deliveries to it fail.

* An Object Lock default retention
* A bucket policy that denies uploads without an encryption header

### If the end customer holds the bucket and key

The end customer gives your AWS role this access so that you can [save the bucket on their project](https://platform.claude.com/docs/en/manage-claude/enterprise-frontier-safeguards/platforms-amazon-bedrock#save-bucket-and-key):

* `s3:GetObject` and `s3:PutObject`, only on `amazon-bedrock-retention-storage-validation/*`
* `kms:GenerateDataKey` and `kms:Decrypt` on the key

The transcripts that the end customer receives leave out your system prompt and tool definitions. Don’t put their users’ content in the system prompt, because their reviewers won’t see it. For more, read [What your customer can see](https://platform.claude.com/docs/en/manage-claude/enterprise-frontier-safeguards/platforms-customer-bucket#what-your-customer-can-see).

## 3. Onboard an end customer

Repeat this step for each end customer who uses EFS, after you’ve chosen or [set up their bucket and key](https://platform.claude.com/docs/en/manage-claude/enterprise-frontier-safeguards/platforms-amazon-bedrock#bucket-and-key). If they already have a user profile, buy API access from you, or serve Claude to their own customers, first read [Other kinds of end customer](https://platform.claude.com/docs/en/manage-claude/enterprise-frontier-safeguards/platforms-amazon-bedrock#other-end-customers).

### Check that they’re eligible

The [eligibility check](https://platform.claude.com/docs/en/manage-claude/enterprise-frontier-safeguards/platforms-onboard#check-eligibility) is the same as on Claude Platform. Get the ID of Anthropic’s newest eligibility list, which starts with `elst_`:

<CodeGroup>
  <CodeGroupItem>
    The cURL samples that call the Claude API get an access token from [CLI sign-in](https://platform.claude.com/docs/en/cli-sdks-libraries/cli/authentication). A workload, such as a server, sends its [federation token](https://platform.claude.com/docs/en/manage-claude/workload-identity-federation#authenticate-from-your-workload) in the `Authorization` header instead.

    ```bash cURL
    curl "https://api.anthropic.com/v1/user_profiles/eligibility_lists?policy=efs_edc_20261119&limit=1" \
      -H "Authorization: Bearer $(ant auth print-credentials --access-token)" \
      -H "anthropic-version: 2026-10-21" \
      -H "anthropic-beta: platform-efs-attestation-2026-11-05"
    ```
  </CodeGroupItem>

  ```bash CLI
  ant beta:user-profiles:eligibility-lists list \
    --policy efs_edc_20261119 \
    --limit 1 \
    --max-items 1
  ```

  ```python Python
  client = anthropic.Anthropic()

  page = client.beta.user_profiles.eligibility_lists.list(
      policy="efs_edc_20261119",
      limit=1,
  )

  for version in page.data:
      print(version.id, version.file.size_bytes, version.file.sha256)
  ```

  ```typescript TypeScript
  const client = new Anthropic();

  const page = await client.beta.userProfiles.eligibilityLists.list({
    policy: "efs_edc_20261119",
    limit: 1
  });

  for (const version of page.data) {
    console.log(version.id, version.file.size_bytes, version.file.sha256);
  }
  ```

  ```csharp C#
  AnthropicClient client = new();

  var page = await client.Beta.UserProfiles.EligibilityLists.List(
      new() { Policy = "efs_edc_20261119", Limit = 1 }
  );

  foreach (var version in page.Items)
  {
      Console.WriteLine($"{version.ID} {version.File.SizeBytes} {version.File.Sha256}");
  }
  ```

  ```go Go
  client := anthropic.NewClient()

  page, err := client.Beta.UserProfiles.EligibilityLists.List(
  	context.Background(),
  	anthropic.BetaUserProfileEligibilityListListParams{
  		Policy: "efs_edc_20261119",
  		Limit:  anthropic.Int(1),
  	},
  )
  if err != nil {
  	log.Fatal(err)
  }

  for _, version := range page.Data {
  	fmt.Println(version.ID, version.File.SizeBytes, version.File.Sha256)
  }
  ```

  ```java Java
  import com.anthropic.models.beta.userprofiles.eligibilitylists.EligibilityListListParams;

  void main() {
      AnthropicClient client = AnthropicOkHttpClient.fromEnv();

      var params = EligibilityListListParams.builder()
          .policy("efs_edc_20261119")
          .limit(1)
          .build();
      var page = client.beta().userProfiles().eligibilityLists().list(params);

      for (var version : page.data()) {
          IO.println(version.id() + " " + version.file().sizeBytes() + " " + version.file().sha256());
      }
  }
  ```

  ```php PHP
  $client = new Client();

  $page = $client->beta->userProfiles->eligibilityLists->list(
      policy: 'efs_edc_20261119',
      limit: 1,
  );

  foreach ($page->getItems() as $version) {
      echo "{$version->id} {$version->file->sizeBytes} {$version->file->sha256}\n";
  }
  ```

  ```ruby Ruby
  client = Anthropic::Client.new

  page = client.beta.user_profiles.eligibility_lists.list(
    policy: "efs_edc_20261119",
    limit: 1
  )

  page.data.each do |version|
    puts "#{version.id} #{version.file.size_bytes} #{version.file.sha256}"
  end
  ```

  ```rust Rust
  let client = Client::from_env()?;

  let params = EligibilityListListParams::new("efs_edc_20261119").limit(1);
  let lists = client.beta().user_profiles().eligibility_lists();
  let page = lists.list(params).await?;

  for version in page.data {
      let file = version.file;
      println!("{} {} {}", version.id, file.size_bytes, file.sha256);
  }
  ```
</CodeGroup>

[Download the list](https://platform.claude.com/docs/en/api/beta/user_profiles/eligibility_lists/download) to your own systems and [look for the end customer in it](https://platform.claude.com/docs/en/manage-claude/user-profiles/check-eligibility#match-your-end-customers). Your Anthropic account team has a script for this. If the end customer isn’t on the list, ask your account team.

### Create their user profile

Create the profile and attest that the end customer is on the list. Use the list ID from the previous step:

<CodeGroup>
  ```bash cURL
  curl https://api.anthropic.com/v1/user_profiles \
    -H "Authorization: Bearer $(ant auth print-credentials --access-token)" \
    -H "anthropic-version: 2026-10-21" \
    -H "anthropic-beta: platform-efs-attestation-2026-11-05" \
    -H "content-type: application/json" \
    -d '{
      "name": "Example Co",
      "policy_attestations": {
        "efs_edc_20261119": {
          "type": "list",
          "eligibility_list_id": "elst_011CZkZEw1jJdr7oATSiWoB2"
        }
      }
    }'
  ```

  ```bash CLI
  ant beta:user-profiles create \
    --name "Example Co" \
    --beta platform-efs-attestation-2026-11-05 <<YAML
  policy_attestations:
    efs_edc_20261119:
      type: list
      eligibility_list_id: elst_011CZkZEw1jJdr7oATSiWoB2
  YAML
  ```

  ```python Python
  client = anthropic.Anthropic()

  profile = client.beta.user_profiles.create(
      name="Example Co",
      policy_attestations={
          "efs_edc_20261119": {
              "type": "list",
              "eligibility_list_id": "elst_011CZkZEw1jJdr7oATSiWoB2",
          },
      },
      betas=["platform-efs-attestation-2026-11-05"],
  )

  print(profile.id)
  ```

  ```typescript TypeScript
  const client = new Anthropic();

  const profile = await client.beta.userProfiles.create({
    name: "Example Co",
    policy_attestations: {
      efs_edc_20261119: {
        type: "list",
        eligibility_list_id: "elst_011CZkZEw1jJdr7oATSiWoB2"
      }
    },
    betas: ["platform-efs-attestation-2026-11-05"]
  });

  console.log(profile.id);
  ```

  ```csharp C#
  using Anthropic.Models.Beta.UserProfiles;

  AnthropicClient client = new();

  var profile = await client.Beta.UserProfiles.Create(
      new()
      {
          Name = "Example Co",
          PolicyAttestations = new Dictionary<string, BetaUserProfilePolicyAttestationParams?>
          {
              ["efs_edc_20261119"] = new BetaUserProfilePolicyAttestationListMatch(
                  "elst_011CZkZEw1jJdr7oATSiWoB2"
              ),
          },
          Betas = ["platform-efs-attestation-2026-11-05"],
      }
  );

  Console.WriteLine(profile.ID);
  ```

  ```go Go
  client := anthropic.NewClient()

  profile, err := client.Beta.UserProfiles.New(
  	context.Background(),
  	anthropic.BetaUserProfileNewParams{
  		Name: anthropic.String("Example Co"),
  		PolicyAttestations: map[string]anthropic.BetaUserProfilePolicyAttestationParamsUnion{
  			"efs_edc_20261119": anthropic.BetaUserProfilePolicyAttestationParamsOfList(
  				"elst_011CZkZEw1jJdr7oATSiWoB2",
  			),
  		},
  		Betas: []anthropic.AnthropicBeta{"platform-efs-attestation-2026-11-05"},
  	},
  )
  if err != nil {
  	log.Fatal(err)
  }

  fmt.Println(profile.ID)
  ```

  ```java Java
  import com.anthropic.core.JsonValue;
  import com.anthropic.models.beta.userprofiles.UserProfileCreateParams;

  void main() {
      AnthropicClient client = AnthropicOkHttpClient.fromEnv();

      var attestations = UserProfileCreateParams.PolicyAttestations.builder()
          .putAdditionalProperty("efs_edc_20261119", JsonValue.from(Map.of(
              "type", "list",
              "eligibility_list_id", "elst_011CZkZEw1jJdr7oATSiWoB2")))
          .build();
      var params = UserProfileCreateParams.builder()
          .name("Example Co")
          .policyAttestations(attestations)
          .addBeta("platform-efs-attestation-2026-11-05")
          .build();
      var profile = client.beta().userProfiles().create(params);

      IO.println(profile.id());
  }
  ```

  ```php PHP
  use Anthropic\Beta\UserProfiles\BetaUserProfilePolicyAttestationListMatch;

  $client = new Client();

  $profile = $client->beta->userProfiles->create(
      name: 'Example Co',
      policyAttestations: [
          'efs_edc_20261119' => BetaUserProfilePolicyAttestationListMatch::with(
              eligibilityListID: 'elst_011CZkZEw1jJdr7oATSiWoB2',
          ),
      ],
      betas: ['platform-efs-attestation-2026-11-05'],
  );

  echo $profile->id, PHP_EOL;
  ```

  ```ruby Ruby
  client = Anthropic::Client.new

  profile = client.beta.user_profiles.create(
    name: "Example Co",
    policy_attestations: {
      efs_edc_20261119: {
        type: :list,
        eligibility_list_id: "elst_011CZkZEw1jJdr7oATSiWoB2"
      }
    },
    betas: ["platform-efs-attestation-2026-11-05"]
  )

  puts profile.id
  ```

  ```rust Rust
  use anthropic::{
      Client,
      types::beta::{
          AnthropicBeta,
          user_profiles::{BetaUserProfilePolicyAttestationParams, UserProfileCreateParams},
      },
  };

  #[tokio::main]
  async fn main() -> anthropic::Result<()> {
      let client = Client::from_env()?;

      let attestation = BetaUserProfilePolicyAttestationParams::list("elst_011CZkZEw1jJdr7oATSiWoB2");
      let params = UserProfileCreateParams::new()
          .name("Example Co")
          .policy_attestations([("efs_edc_20261119", attestation)])
          .add_beta(AnthropicBeta::PlatformEfsAttestation2026_11_05);
      let profile = client.beta().user_profiles().create(params).await?;

      println!("{}", profile.id);
      Ok(())
  }
  ```
</CodeGroup>

Store the profile’s ID, which starts with `uprof_`, as `PROFILE_ID`. Before you go on, [wait for Anthropic to approve the profile](https://platform.claude.com/docs/en/manage-claude/enterprise-frontier-safeguards/platforms-onboard#check-status). Retrieve it and check that `programs.efs.status` (csharp, go: `Programs.Efs.Status`) is `active`:

<CodeGroup>
  ```bash cURL
  curl "https://api.anthropic.com/v1/user_profiles/$PROFILE_ID" \
    -H "Authorization: Bearer $(ant auth print-credentials --access-token)" \
    -H "anthropic-version: 2026-10-21"
  ```

  ```bash CLI
  ant user-profiles retrieve --user-profile-id "$PROFILE_ID"
  ```

  ```python Python
  client = anthropic.Anthropic()

  profile = client.user_profiles.retrieve(profile_id)

  print(profile.programs)
  ```

  ```typescript TypeScript
  const client = new Anthropic();

  const profile = await client.userProfiles.retrieve(profileId);

  console.log(profile.programs);
  ```

  ```csharp C#
  AnthropicClient client = new();

  var profile = await client.UserProfiles.Retrieve(profileId);

  Console.WriteLine(profile.Programs);
  ```

  ```go Go
  client := anthropic.NewClient()

  profile, err := client.UserProfiles.Get(
  	context.Background(),
  	profileID,
  	anthropic.UserProfileGetParams{},
  )
  if err != nil {
  	log.Fatal(err)
  }

  fmt.Println(profile.Programs.RawJSON())
  ```

  ```java Java
  AnthropicClient client = AnthropicOkHttpClient.fromEnv();

  var profile = client.userProfiles().retrieve(profileId);

  IO.println(profile.programs());
  ```

  ```php PHP
  $client = new Client();

  $profile = $client->userProfiles->retrieve($profileId);

  echo json_encode($profile->programs, JSON_PRETTY_PRINT), PHP_EOL;
  ```

  ```ruby Ruby
  client = Anthropic::Client.new

  profile = client.user_profiles.retrieve(profile_id)

  puts profile.programs
  ```

  ```rust Rust
  let client = Client::from_env()?;

  let profile = client.user_profiles().retrieve(&profile_id).await?;

  println!("{:#?}", profile.programs);
  ```
</CodeGroup>

### Create their project

Create a Bedrock project for this end customer alone:

```bash
aws bedrock create-project \
  --name example-co \
  --data-retention mode=aws_review \
  --region us-east-1
```

Keep the project’s ID (`PROJECT_ID`) and ARN from the response.

Never reuse a project or user profile for another end customer.

### Link the project to the profile

Get a new application token for the project. The token lasts about an hour.

```bash
aws bedrock start-trusted-access-program-project-application \
  --program-identifier anthropic-efs \
  --project-identifier "$PROJECT_ID" \
  --region us-east-1
```

Store the response’s `applicationToken` in the `APPLICATION_TOKEN` environment variable.

Then, link the project and the profile with a credential that belongs to an Organization Admin. The SDK has no method for this endpoint, so send a custom request. Put the profile’s ID in the path, and set `workspace_arn` to the project’s ARN, exactly as AWS returned it:

<CodeGroup exclude="shell:CLI">
  ```bash cURL
  curl "https://api.anthropic.com/v1/user_profiles/$PROFILE_ID/providers/aws/bedrock_workspaces" \
    -H "Authorization: Bearer $(ant auth print-credentials --access-token)" \
    -H "anthropic-version: 2026-10-21" \
    -H "anthropic-beta: user-profiles-bedrock-workspaces-2026-10-21" \
    -H "content-type: application/json" \
    -d @- <<JSON
  {
    "workspace_arn": "arn:aws:bedrock:us-east-1:123456789012:project/proj_abc123def456",
    "application_token": "$APPLICATION_TOKEN"
  }
  JSON
  ```

  <CodeGroupItem language="CLI">
    The `ant` CLI has no command for this request. Use cURL, which works with your CLI sign-in.
  </CodeGroupItem>

  ```python Python
  client = anthropic.Anthropic()

  profile_id = "uprof_011CZkZCu8hGbp5mYRQgUmz9"

  link = client.post(
      f"/v1/user_profiles/{profile_id}/providers/aws/bedrock_workspaces",
      cast_to=object,
      body={
          "workspace_arn": "arn:aws:bedrock:us-east-1:123456789012:project/proj_abc123def456",
          "application_token": os.environ["APPLICATION_TOKEN"],
      },
      options={
          "headers": {"anthropic-beta": "user-profiles-bedrock-workspaces-2026-10-21"},
      },
  )

  print(link)
  ```

  ```typescript TypeScript
  const client = new Anthropic();

  const profileId = "uprof_011CZkZCu8hGbp5mYRQgUmz9";

  const response = await client.post(
    `/v1/user_profiles/${profileId}/providers/aws/bedrock_workspaces`,
    {
      headers: { "anthropic-beta": "user-profiles-bedrock-workspaces-2026-10-21" },
      body: {
        workspace_arn: "arn:aws:bedrock:us-east-1:123456789012:project/proj_abc123def456",
        application_token: process.env.APPLICATION_TOKEN
      }
    }
  );

  console.log(response);
  ```

  ```csharp C#
  using System.Text;
  using System.Text.Json.Nodes;

  var profileId = "uprof_011CZkZCu8hGbp5mYRQgUmz9";
  // Set ANTHROPIC_AUTH_TOKEN to the output of `ant auth print-credentials --access-token`
  var authToken = Environment.GetEnvironmentVariable("ANTHROPIC_AUTH_TOKEN");

  using HttpClient http = new();
  http.DefaultRequestHeaders.Authorization = new("Bearer", authToken);
  http.DefaultRequestHeaders.Add("anthropic-version", "2026-10-21");
  http.DefaultRequestHeaders.Add("anthropic-beta", "user-profiles-bedrock-workspaces-2026-10-21");

  JsonObject body = new()
  {
      ["workspace_arn"] = "arn:aws:bedrock:us-east-1:123456789012:project/proj_abc123def456",
      ["application_token"] = Environment.GetEnvironmentVariable("APPLICATION_TOKEN"),
  };

  using var response = await http.PostAsync(
      $"https://api.anthropic.com/v1/user_profiles/{profileId}/providers/aws/bedrock_workspaces",
      new StringContent(body.ToJsonString(), Encoding.UTF8, "application/json")
  );

  Console.WriteLine(await response.Content.ReadAsStringAsync());
  ```

  ```go Go
  client := anthropic.NewClient()

  var response []byte
  err := client.Post(
  	context.Background(),
  	"/v1/user_profiles/uprof_011CZkZCu8hGbp5mYRQgUmz9/providers/aws/bedrock_workspaces",
  	map[string]string{
  		"workspace_arn":     "arn:aws:bedrock:us-east-1:123456789012:project/proj_abc123def456",
  		"application_token": os.Getenv("APPLICATION_TOKEN"),
  	},
  	&response,
  	option.WithHeader("anthropic-beta", "user-profiles-bedrock-workspaces-2026-10-21"),
  )
  if err != nil {
  	log.Fatal(err)
  }

  fmt.Println(string(response))
  ```

  ```java Java
  import com.anthropic.core.http.HttpMethod;
  import com.anthropic.core.http.HttpRequest;
  import com.anthropic.core.http.HttpRequestBody;

  void main() throws IOException {
      AnthropicClient client = AnthropicOkHttpClient.fromEnv();
      var options = client.options();

      var request = HttpRequest.builder()
          .method(HttpMethod.POST)
          .baseUrl(options.baseUrl())
          .addPathSegments("v1", "user_profiles", "uprof_011CZkZCu8hGbp5mYRQgUmz9")
          .addPathSegments("providers", "aws", "bedrock_workspaces")
          .headers(options.headers())
          .putHeader("anthropic-version", "2026-10-21")
          .putHeader("anthropic-beta", "user-profiles-bedrock-workspaces-2026-10-21")
          .body(HttpRequestBody.ofJson(Map.of(
              "workspace_arn", "arn:aws:bedrock:us-east-1:123456789012:project/proj_abc123def456",
              "application_token", System.getenv("APPLICATION_TOKEN"))))
          .build();

      try (var response = options.httpClient().execute(request)) {
          IO.println(new String(response.body().readAllBytes()));
      }
  }
  ```

  ```php PHP
  $client = new Client();

  $response = $client->request(
      method: 'post',
      path: '/v1/user_profiles/uprof_011CZkZCu8hGbp5mYRQgUmz9/providers/aws/bedrock_workspaces',
      headers: ['anthropic-beta' => 'user-profiles-bedrock-workspaces-2026-10-21'],
      body: [
          'workspace_arn' => 'arn:aws:bedrock:us-east-1:123456789012:project/proj_abc123def456',
          'application_token' => getenv('APPLICATION_TOKEN'),
      ],
  );

  echo $response->getBody(), PHP_EOL;
  ```

  ```ruby Ruby
  client = Anthropic::Client.new
  profile_id = "uprof_011CZkZCu8hGbp5mYRQgUmz9"

  response = client.request(
    method: :post,
    path: "/v1/user_profiles/#{profile_id}/providers/aws/bedrock_workspaces",
    headers: { "anthropic-beta" => "user-profiles-bedrock-workspaces-2026-10-21" },
    body: {
      workspace_arn: "arn:aws:bedrock:us-east-1:123456789012:project/proj_abc123def456",
      application_token: ENV.fetch("APPLICATION_TOKEN")
    }
  )

  puts response
  ```

  ```rust Rust
  use anthropic::Client;
  use serde_json::{Value, json};

  #[tokio::main]
  async fn main() -> anthropic::Result<()> {
      let client = Client::from_env()?;

      let profile_id = "uprof_011CZkZCu8hGbp5mYRQgUmz9";
      let token = std::env::var("APPLICATION_TOKEN").expect("APPLICATION_TOKEN must be set");

      let path = format!("/v1/user_profiles/{profile_id}/providers/aws/bedrock_workspaces");
      let beta = "user-profiles-bedrock-workspaces-2026-10-21";
      let response: Value = client
          .post(path)
          .header("anthropic-beta", beta)
          .json_body(&json!({
              "workspace_arn": "arn:aws:bedrock:us-east-1:123456789012:project/proj_abc123def456",
              "application_token": token,
          }))
          .await?;

      println!("{response:#}");
      Ok(())
  }
  ```
</CodeGroup>

A successful response has an ID that starts with `bewo_`.

### Save the bucket and key on the project

Save them on each project, not on your account. Use the key’s ARN, the bucket’s ARN, and the ID of the account that owns the bucket:

```bash
aws bedrock put-project-data-retention-storage \
  --project-identifier "$PROJECT_ID" \
  --model-provider anthropic \
  --storage-destination customer_managed \
  --storage-configuration "kmsKeyArn=arn:aws:kms:us-east-1:111122223333:key/1234abcd-12ab-34cd-56ef-1234567890ab,s3BucketArn=arn:aws:s3:::amzn-s3-demo-bucket,s3BucketOwner=111122223333" \
  --region us-east-1
```

If AWS returns a `ConflictException`, Anthropic’s approval hasn’t reached AWS yet. Try again in a few minutes.

### Turn on EFS for the project

Enroll the project in EFS:

```bash
aws bedrock put-trusted-access-program-project-enrollment \
  --program-identifier anthropic-efs \
  --project-identifier "$PROJECT_ID" \
  --opt-in enabled \
  --region us-east-1
```

## 4. Send requests

Send every EFS request to the `bedrock-runtime` endpoint in the project’s Region, and name both the project and its linked user profile. With a missing or different profile, the request fails with a 400 error. A request that names no project can be served without EFS and with no error.

With the Anthropic SDK, [install the latest version and its Bedrock package](https://platform.claude.com/docs/en/build-with-claude/claude-in-amazon-bedrock#install-an-sdk). Its `bedrock-runtime` client calls `InvokeModel`, so send the project ID in the `X-Amzn-Bedrock-ProjectIdentifier` header. The SDK’s workspace ID argument doesn’t name the project.

<CodeGroup exclude="shell:CLI">
  ```bash cURL
  curl https://bedrock-runtime.us-east-1.amazonaws.com/anthropic/v1/messages \
    --aws-sigv4 "aws:amz:us-east-1:bedrock" \
    -u "$AWS_ACCESS_KEY_ID:$AWS_SECRET_ACCESS_KEY" \
    -H "x-amz-security-token: $AWS_SESSION_TOKEN" \
    -H "content-type: application/json" \
    -H "anthropic-version: 2023-06-01" \
    -H "anthropic-workspace-id: proj_abc123def456" \
    -d '{
      "model": "us.anthropic.claude-fable-5-2",
      "max_tokens": 128,
      "messages": [{"role": "user", "content": "Hello"}],
      "user_profile_id": "uprof_011CZkZCu8hGbp5mYRQgUmz9"
    }'
  ```

  <CodeGroupItem language="CLI">
    The `ant` CLI can’t name a Bedrock project on this request. Use cURL or the SDK.
  </CodeGroupItem>

  ```python Python
  from anthropic import AnthropicBedrock

  client = AnthropicBedrock(aws_region="us-east-1")

  message = client.messages.create(
      model="us.anthropic.claude-fable-5-2",
      max_tokens=128,
      messages=[{"role": "user", "content": "Hello"}],
      user_profile_id="uprof_011CZkZCu8hGbp5mYRQgUmz9",
      extra_headers={"X-Amzn-Bedrock-ProjectIdentifier": "proj_abc123def456"},
  )

  print(message.content)
  ```

  ```typescript TypeScript
  import { AnthropicBedrock } from "@anthropic-ai/bedrock-sdk";

  const client = new AnthropicBedrock({ awsRegion: "us-east-1" });

  const message = await client.messages.create(
    {
      model: "us.anthropic.claude-fable-5-2",
      max_tokens: 128,
      messages: [{ role: "user", content: "Hello" }],
      user_profile_id: "uprof_011CZkZCu8hGbp5mYRQgUmz9"
    },
    { headers: { "X-Amzn-Bedrock-ProjectIdentifier": "proj_abc123def456" } }
  );

  console.log(message);
  ```

  ```csharp C#
  using Anthropic.Bedrock;
  using Anthropic.Models.Messages;

  // Set AWS_REGION to us-east-1
  AnthropicBedrockClient client = new(
      await AnthropicBedrockCredentialsHelper.FromEnv()
          ?? throw new InvalidOperationException("AWS credentials not configured.")
  );

  var message = await client
      .WithOptions(options =>
          options with
          {
              ExtraHeaders = new Dictionary<string, string>
              {
                  ["X-Amzn-Bedrock-ProjectIdentifier"] = "proj_abc123def456",
              },
          }
      )
      .Messages.Create(
          new()
          {
              Model = "us.anthropic.claude-fable-5-2",
              MaxTokens = 128,
              Messages = [new UserMessageParam { Content = "Hello" }],
              UserProfileID = "uprof_011CZkZCu8hGbp5mYRQgUmz9",
          }
      );

  Console.WriteLine(message);
  ```

  ```go Go
  import (
  	"context"
  	"fmt"
  	"log"

  	"github.com/anthropics/anthropic-sdk-go/v2"
  	"github.com/anthropics/anthropic-sdk-go/v2/bedrock"
  	"github.com/anthropics/anthropic-sdk-go/v2/option"
  	"github.com/aws/aws-sdk-go-v2/config"
  )

  func main() {
  	ctx := context.Background()
  	client := anthropic.NewClient(
  		bedrock.WithLoadDefaultConfig(ctx, config.WithRegion("us-east-1")),
  	)

  	message, err := client.Messages.New(
  		ctx,
  		anthropic.MessageNewParams{
  			Model:     "us.anthropic.claude-fable-5-2",
  			MaxTokens: 128,
  			Messages: []anthropic.MessageParam{
  				anthropic.NewUserMessage(anthropic.NewTextBlock("Hello")),
  			},
  			UserProfileID: anthropic.String("uprof_011CZkZCu8hGbp5mYRQgUmz9"),
  		},
  		option.WithHeader("X-Amzn-Bedrock-ProjectIdentifier", "proj_abc123def456"),
  	)
  	if err != nil {
  		log.Fatal(err)
  	}

  	fmt.Println(message.RawJSON())
  }
  ```

  ```java Java
  import com.anthropic.bedrock.backends.BedrockBackend;
  import com.anthropic.models.messages.MessageCreateParams;
  import software.amazon.awssdk.auth.credentials.DefaultCredentialsProvider;
  import software.amazon.awssdk.regions.Region;

  void main() {
      AnthropicClient client = AnthropicOkHttpClient.builder()
          .backend(BedrockBackend.builder()
              .awsCredentialsProvider(DefaultCredentialsProvider.builder().build())
              .region(Region.US_EAST_1)
              .build())
          .build();

      var params = MessageCreateParams.builder()
          .model("us.anthropic.claude-fable-5-2")
          .maxTokens(128L)
          .addUserMessage("Hello")
          .userProfileId("uprof_011CZkZCu8hGbp5mYRQgUmz9")
          .putAdditionalHeader("X-Amzn-Bedrock-ProjectIdentifier", "proj_abc123def456")
          .build();
      var message = client.messages().create(params);

      IO.println(message.content());
  }
  ```

  ```php PHP
  use Anthropic\Bedrock\Client as BedrockClient;

  $client = BedrockClient::fromEnvironment(region: 'us-east-1');

  $message = $client->messages->create(
      maxTokens: 128,
      messages: [['role' => 'user', 'content' => 'Hello']],
      model: 'us.anthropic.claude-fable-5-2',
      userProfileID: 'uprof_011CZkZCu8hGbp5mYRQgUmz9',
      requestOptions: [
          'extraHeaders' => [
              'X-Amzn-Bedrock-ProjectIdentifier' => 'proj_abc123def456',
          ],
      ],
  );

  echo json_encode($message, JSON_PRETTY_PRINT), PHP_EOL;
  ```

  ```ruby Ruby
  # Requires the aws-sdk-bedrockruntime gem
  client = Anthropic::BedrockClient.new(aws_region: "us-east-1")

  message = client.messages.create(
    model: "us.anthropic.claude-fable-5-2",
    max_tokens: 128,
    messages: [{ role: "user", content: "Hello" }],
    user_profile_id: "uprof_011CZkZCu8hGbp5mYRQgUmz9",
    request_options: {
      extra_headers: { "X-Amzn-Bedrock-ProjectIdentifier" => "proj_abc123def456" }
    }
  )

  puts message
  ```

  ```rust Rust
  // cargo add anthropic --features bedrock
  use anthropic::{
      platforms::bedrock,
      types::messages::{MessageCreateParams, MessageParam},
  };

  #[tokio::main]
  async fn main() -> anthropic::Result<()> {
      let client = bedrock::ClientBuilder::from_env()
          .region("us-east-1")
          .build()?;

      let model = "us.anthropic.claude-fable-5-2";
      let params = MessageCreateParams::builder()
          .model(model)
          .max_tokens(128)
          .messages([MessageParam::user("Hello")])
          .user_profile_id("uprof_011CZkZCu8hGbp5mYRQgUmz9")
          .build();
      let message = client
          .messages()
          .create(params)
          .header("X-Amzn-Bedrock-ProjectIdentifier", "proj_abc123def456")
          .await?;

      println!("{}", message.text());
      Ok(())
  }
  ```
</CodeGroup>

Each API, including its streaming version, takes the two IDs in its own way:

| API | Project ID | `user_profile_id` |
| ----- | ----- | ----- |
| Messages | `anthropic-workspace-id` header | Body |
| `InvokeModel` | `X-Amzn-Bedrock-ProjectIdentifier` header | Body |
| `Converse` | `projectIdentifier` in the body | `additionalModelRequestFields` |

In an AWS SDK, pass the project ID as `projectIdentifier`. A request that names an end customer’s project can’t use an application inference profile.

## Review Safety Cases

When automated review finds possible misuse, a Case file appears in the bucket under `review-cases/`. It lists the flagged transcripts. Whoever holds the bucket should:

1. Read the transcripts and [investigate the Safety Case](https://platform.claude.com/docs/en/manage-claude/enterprise-frontier-safeguards/flagged-cases#investigate).
2. Within 7 calendar days of the Case’s arrival, save a response as `review-responses/CASE_ID.json`, with the Case’s ID as `CASE_ID`. Use only the following fields, because a response with other fields is dropped.

```json
{
  "schema_version": 1,
  "case_id": "<id from the Case file>",
  "submitted_at": "2026-12-17T19:12:40Z",
  "determination": "no_violation",
  "policy_categories": [],
  "verdicts": []
}
```

For a violation, set `determination` to `violation` and copy the Case’s `policy_categories` that you confirmed, up to four. If none fits, use the category `other`.

If an end customer’s Safety Cases go unanswered and Anthropic can’t reach you, that end customer might lose access to [the models that EFS covers](https://platform.claude.com/docs/en/manage-claude/enterprise-frontier-safeguards/platforms#availability). To ask for access back, contact your Anthropic account team.

## Keep access working

[Track each end customer’s approval status](https://platform.claude.com/docs/en/manage-claude/enterprise-frontier-safeguards/platforms-manage-customers#respond-to-status-changes), and [use the newest eligibility list](https://platform.claude.com/docs/en/manage-claude/enterprise-frontier-safeguards/platforms-manage-customers#check-for-new-versions) for new end customers.

If a key or bucket becomes unavailable, restore access within 24 hours. After that, the end customers who use that bucket and key can lose access to [the models that EFS covers](https://platform.claude.com/docs/en/manage-claude/enterprise-frontier-safeguards/platforms#availability).

## Turn off EFS for an end customer

Without EFS, Amazon stores and reviews an end customer’s retained requests. When an end customer leaves EFS or loses approval, do the following:

1. [Send their requests without a project](https://platform.claude.com/docs/en/manage-claude/enterprise-frontier-safeguards/platforms-amazon-bedrock#without-efs).
2. Repeat [Turn on EFS for the project](https://platform.claude.com/docs/en/manage-claude/enterprise-frontier-safeguards/platforms-amazon-bedrock#turn-on-efs) with `--opt-in disabled`.

After that, requests that still name the project can fail with a 400 error.

## Other kinds of end customer

Some end customers need a change to their user profile:

| The end customer | What to do |
| ----- | ----- |
| Has a user profile and keeps it | [Mark that profile as eligible](https://platform.claude.com/docs/en/manage-claude/enterprise-frontier-safeguards/platforms-onboard#mark-eligible) instead of creating one. |
| Needs a different user profile | The profile shouldn’t change, but if you need to change it, don’t change it more than once in any 30-day period.<br />A linked project can’t move to another profile, so repeat [Onboard an end customer](https://platform.claude.com/docs/en/manage-claude/enterprise-frontier-safeguards/platforms-amazon-bedrock#onboard) with a new profile and a new project. |
| Buys API access from you | [Set the profile’s access type](https://platform.claude.com/docs/en/manage-claude/user-profiles/attribute-requests#decide-who-gets-a-profile) to `passthrough`. |
| Serves Claude to their own customers | [Use two user profiles](https://platform.claude.com/docs/en/manage-claude/enterprise-frontier-safeguards/platforms-eligibility-rules#customers-who-serve-claude), because only their internal use gets EFS. |

### If an end customer doesn’t use EFS

End customers without EFS don’t need a project. [Create their user profile](https://platform.claude.com/docs/en/manage-claude/user-profiles/attribute-requests#send-the-create-request) without the attestation, and send only their [user profile ID](https://platform.claude.com/docs/en/manage-claude/user-profiles/platforms#amazon-bedrock-models). If their requests are retained, Amazon stores and reviews them.

To serve them Claude Fable models or Claude Opus 5.6, set your account’s retention mode in each Region that you use:

```bash
aws bedrock put-account-data-retention --mode aws_review --region us-east-1
```

## What differs on Amazon Bedrock

The EFS pages that this page links to describe Claude Platform. Read them with these changes:

| Where a page describes | On Amazon Bedrock |
| ----- | ----- |
| A workspace with EFS on | Use the end customer’s project. |
| A workspace without EFS | [Send requests without a project](https://platform.claude.com/docs/en/manage-claude/enterprise-frontier-safeguards/platforms-amazon-bedrock#without-efs). |
| Setting up storage | [Set it up through AWS](https://platform.claude.com/docs/en/manage-claude/enterprise-frontier-safeguards/platforms-amazon-bedrock#bucket-and-key). |
| Getting Safety Cases | They come [only as files](https://platform.claude.com/docs/en/manage-claude/enterprise-frontier-safeguards/platforms-amazon-bedrock#review-safety-cases). |
| Alerts for new Safety Cases | Use [S3 event notifications](https://platform.claude.com/docs/en/manage-claude/enterprise-frontier-safeguards/platforms-amazon-bedrock#create-bucket-and-key). |

## More on EFS for your customers

<CardGroup cols={1}>
  <Card title="Offer EFS to your customers" icon="shield" href="https://platform.claude.com/docs/en/manage-claude/enterprise-frontier-safeguards/platforms">
    How it works, and which path fits.
  </Card>
</CardGroup>