---
title: Offer Enterprise Frontier Safeguards on Claude Models on Google Cloud (Google managed)
url: https://platform.claude.com/docs/en/manage-claude/enterprise-frontier-safeguards/platforms-claude-on-google-cloud
description: Set up your Google Cloud project as an Enterprise Frontier Safeguards platform, onboard each end customer, and send their requests.
---

This guide is for platforms: companies that serve Claude to their own customers (“end customers”) from a Google Cloud project. With [Enterprise Frontier Safeguards (EFS)](https://platform.claude.com/docs/en/manage-claude/enterprise-frontier-safeguards/overview), retained prompts and responses are stored in a Cloud Storage bucket in your own project. EFS is in beta, which Google Cloud calls Preview. For background, see [Offer Enterprise Frontier Safeguards to your customers](https://platform.claude.com/docs/en/manage-claude/enterprise-frontier-safeguards/platforms).

Each end customer has their own [user profile](https://platform.claude.com/docs/en/manage-claude/user-profiles), and you send its ID on every request you make for them. That way, an issue with one end customer can be isolated from the others.

<Frame>
  ![Two end customers, each with their own user profile, whose requests go through your Google Cloud project](https://platform.claude.com/docs/images/efs-for-your-customers-claude-on-google-cloud.svg)

  Two end customers, A and B, are side by side. Each has their own user profile in your Anthropic organization. Requests for both go through your Google Cloud project, which has Enterprise Frontier Safeguards (EFS) on and stores retained data in your bucket.
</Frame>

You do steps 1 to 3 once, and step 4 for each end customer.

## Prerequisites

You need four things:

* **Anthropic organization:** One on the [Claude Console](https://platform.claude.com), created as a company and not through Google Cloud Marketplace.
* **Google Cloud project:** One with no production traffic, only for end customers with EFS, where you have the Owner role.
* **Role:** Organization Admin in that Anthropic organization.
* **Tools:** The gcloud CLI (signed in with `gcloud auth login`), the [`ant` CLI](https://platform.claude.com/docs/en/cli-sdks-libraries/cli/quickstart#installation), `jq`, and Terraform 1.9 or later.

If you use [domain-restricted sharing or VPC Service Controls](https://platform.claude.com/docs/en/manage-claude/enterprise-frontier-safeguards/platforms-claude-on-google-cloud#google-cloud-restrictions), talk to your Anthropic account team first.

Do not use EFS for traffic that includes protected health information (PHI), even if you have a Business Associate Agreement (BAA) with your cloud provider. If your company has a BAA with Anthropic, EFS is not currently available for your organization on this platform.

## 1. Get access

Link your projects first, and then ask for Anthropic’s approval.

### Link your Google Cloud projects

<Warning>
  You can’t unlink a project yourself, so check which Anthropic organization you’re signed in to on the Verification Portal.
</Warning>

Don’t use a project that already serves production traffic, because its requests can be refused during setup. If another of your Anthropic organizations uses the project, ask your account team first.

Your buckets and encryption key can be in the project that calls Claude or in another one. Link each project you’ll use:

1. In the [Verification Portal](https://portal.anthropic.com), open **Linked accounts** and click **Link account**.
2. Select **Google Cloud** and enter your project ID.
3. Run the gcloud commands that the portal shows and click **I’ve granted access**.
4. Select **Customer use** and click **Verify**.

### Get approved

Ask your Anthropic account team to approve your organization as an EFS platform. Tell them your organization’s name, whether you’ll use your own encryption key, and the number of each project that will call Claude with EFS:

```bash
gcloud projects describe PROJECT_ID --format='value(projectNumber)'
```

When they ask, [accept the EFS terms](https://platform.claude.com/docs/en/manage-claude/enterprise-frontier-safeguards/platforms-set-up#sign-the-terms) for customer use.

Once you’re approved, they send you the Terraform module for your buckets. Unpack it, and check the files as `module/cms-setup/README.md` describes:

```bash
mkdir module && tar -xf download.tar -C module
```

## 2. Set up storage

You create the buckets and an optional key in Google Cloud, and then tell Anthropic to use them.

### Choose your regions

A region is a group of endpoints. Each one you use needs its own bucket in the location shown:

| Region | Endpoints it covers | Bucket location |
| ----- | ----- | ----- |
| `us` | US multi-region | `us-west3` |
| `eu` | EU multi-region | `europe-west4` |
| `global` | Global | `us-east4` |

To use a regional endpoint, ask your account team first. EFS doesn’t cover batch prediction, and the [other EFS limits](https://platform.claude.com/docs/en/manage-claude/enterprise-frontier-safeguards/setup-google-cloud-agent-platform) also apply. Google lists the [models that EFS covers](https://docs.cloud.google.com/gemini/platform/models/partner-models/claude/enterprise-frontier-safeguards).

### Create your buckets

<Note>
  A bucket’s name must be globally unique, and you can’t change its name or location later.
</Note>

Turn on these services in each project that will hold a bucket or key:

```bash
gcloud services enable \
  storage.googleapis.com cloudkms.googleapis.com iam.googleapis.com \
  --project=BUCKET_PROJECT_ID
```

Save this as `main.tf` next to the `module` folder, with a bucket for [each region you chose](https://platform.claude.com/docs/en/manage-claude/enterprise-frontier-safeguards/platforms-claude-on-google-cloud#choose-regions). Your organization ID is in the Console’s [organization settings](https://platform.claude.com/settings/organization).

<File filename="main.tf">
  ```hcl
  module "anthropic_cms" {
    source           = "./module/cms-setup"
    project_id       = "BUCKET_PROJECT_ID"
    anthropic_org_id = "YOUR_ANTHROPIC_ORGANIZATION_ID"
    contents         = "records_transcripts_cases"

    buckets = {
      us = {
        name           = "YOUR_BUCKET_US"
        location       = "us-west3"
        endpoint_group = "us"
      }
    }
  }

  output "anthropic_enrollment" { value = module.anthropic_cms.enrollment }
  ```
</File>

Keep the `contents` line so that you can [review possible misuse](https://platform.claude.com/docs/en/manage-claude/enterprise-frontier-safeguards/platforms-claude-on-google-cloud#review-safety-cases). Your bucket then holds records (encrypted copies of prompts and responses), Safety Cases, and readable text copies of flagged prompts and responses.

Create the buckets:

```bash
gcloud auth application-default login
terraform init
terraform plan -out=efs.plan
terraform apply efs.plan
```

### Set up bucket notifications

Set up [Pub/Sub notifications](https://cloud.google.com/storage/docs/pubsub-notifications) on each bucket so that you don’t miss a [Safety Case to review](https://platform.claude.com/docs/en/manage-claude/enterprise-frontier-safeguards/platforms-claude-on-google-cloud#review-safety-cases) or a [Safety Notice](https://platform.claude.com/docs/en/manage-claude/enterprise-frontier-safeguards/safety-case-files#notice):

```bash
gcloud services enable pubsub.googleapis.com --project=BUCKET_PROJECT_ID

gcloud storage buckets notifications create gs://YOUR_BUCKET \
  --topic=efs-cases --event-types=OBJECT_FINALIZE \
  --object-prefix=review-cases/ --project=BUCKET_PROJECT_ID

gcloud storage buckets notifications create gs://YOUR_BUCKET \
  --topic=efs-cases --event-types=OBJECT_FINALIZE \
  --object-prefix=review-notices/ --project=BUCKET_PROJECT_ID
```

Each new or updated file now sends a message to the `efs-cases` topic. To get alerts, [create a subscription](https://cloud.google.com/pubsub/docs/create-subscription) for your ticketing or on-call tool.

### Sign in as an admin

The rest of this step calls the Admin API. A Console Admin API key can’t save buckets or keys, so sign in with [admin access](https://platform.claude.com/docs/en/cli-sdks-libraries/cli/authentication#admin-access):

```bash
unset ANTHROPIC_API_KEY
ant auth login --profile admin --admin
export ANTHROPIC_AUTH_TOKEN=$(ant auth print-credentials \
  --profile admin --access-token)
```

The token is short-lived. If a call returns a 401 error, run the `export` command again.

### Optional: Create your own encryption key

With your own key, you can cut off access to the encrypted records by disabling it, which also [stops end customers’ requests](https://platform.claude.com/docs/en/manage-claude/enterprise-frontier-safeguards/platforms-claude-on-google-cloud#keep-access-working). The key doesn’t protect the readable text copies and Safety Cases, which use the bucket’s own encryption.

One key can serve several regions. Create a key ring and key in a `LOCATION` that fits your data residency rules:

```bash
gcloud kms keyrings create KEY_RING \
  --project=KEY_PROJECT_ID --location=LOCATION

gcloud kms keys create KEY \
  --project=KEY_PROJECT_ID --keyring=KEY_RING --location=LOCATION \
  --purpose=encryption --protection-level=hsm
```

Give the EFS key service access to the key. Run these commands for each region that the key serves, with `ar-us`, `ar-eu`, or `ar-global` in the address:

```bash
gcloud kms keys add-iam-policy-binding KEY \
  --project=KEY_PROJECT_ID --keyring=KEY_RING --location=LOCATION \
  --member=serviceAccount:cmek-service@pinnacle-antfort-ar-us.iam.gserviceaccount.com \
  --role=roles/cloudkms.cryptoKeyEncrypterDecrypter

gcloud kms keys add-iam-policy-binding KEY \
  --project=KEY_PROJECT_ID --keyring=KEY_RING --location=LOCATION \
  --member=serviceAccount:cmek-service@pinnacle-antfort-ar-us.iam.gserviceaccount.com \
  --role=roles/cloudkms.viewer
```

Then, register the key and save the ID in the response, which starts with `ekey_`:

<CodeGroup>
  ```bash cURL
  curl https://api.anthropic.com/v1/organizations/external_keys \
    -H "Authorization: Bearer $ANTHROPIC_AUTH_TOKEN" \
    -H "anthropic-version: 2026-10-21" \
    -H "content-type: application/json" \
    -d '{
      "display_name": "efs-google-cloud-us",
      "provider_config": {
        "type": "gcp",
        "key_name": "projects/KEY_PROJECT_ID/locations/LOCATION/keyRings/KEY_RING/cryptoKeys/KEY"
      }
    }'
  ```

  ```bash CLI
  ant organization:external-keys create <<'YAML'
  display_name: efs-google-cloud-us
  provider_config:
    type: gcp
    key_name: projects/KEY_PROJECT_ID/locations/LOCATION/keyRings/KEY_RING/cryptoKeys/KEY
  YAML
  ```

  ```python Python
  client = anthropic.Anthropic()

  external_key = client.organization.external_keys.create(
      display_name="efs-google-cloud-us",
      provider_config={
          "type": "gcp",
          "key_name": "projects/KEY_PROJECT_ID/locations/LOCATION/keyRings/KEY_RING/cryptoKeys/KEY",
      },
  )

  print(external_key.id)
  ```

  ```typescript TypeScript
  const client = new Anthropic();

  const externalKey = await client.organization.externalKeys.create({
    display_name: "efs-google-cloud-us",
    provider_config: {
      type: "gcp",
      key_name: "projects/KEY_PROJECT_ID/locations/LOCATION/keyRings/KEY_RING/cryptoKeys/KEY"
    }
  });

  console.log(externalKey.id);
  ```

  ```csharp C#
  using Anthropic.Models.Organization.ExternalKeys;

  AnthropicClient client = new();

  var externalKey = await client.Organization.ExternalKeys.Create(new()
  {
      DisplayName = "efs-google-cloud-us",
      ProviderConfig = new GcpExternalKeyConfig
      {
          KeyName = "projects/KEY_PROJECT_ID/locations/LOCATION/keyRings/KEY_RING/cryptoKeys/KEY",
      },
  });

  Console.WriteLine(externalKey.ID);
  ```

  ```go Go
  client := anthropic.NewClient()

  externalKey, err := client.Organization.ExternalKeys.New(
  	context.Background(),
  	anthropic.OrganizationExternalKeyNewParams{
  		DisplayName: anthropic.String("efs-google-cloud-us"),
  		ProviderConfig: anthropic.OrganizationExternalKeyNewParamsProviderConfigUnion{
  			OfGCP: &anthropic.GCPExternalKeyConfigParam{
  				KeyName: "projects/KEY_PROJECT_ID/locations/LOCATION/keyRings/KEY_RING/cryptoKeys/KEY",
  			},
  		},
  	},
  )
  if err != nil {
  	log.Fatal(err)
  }

  fmt.Println(externalKey.ID)
  ```

  ```java Java
  import com.anthropic.models.organization.externalkeys.ExternalKeyCreateParams;
  import com.anthropic.models.organization.externalkeys.GcpExternalKeyConfig;

  void main() {
      AnthropicClient client = AnthropicOkHttpClient.fromEnv();

      var params = ExternalKeyCreateParams.builder()
          .displayName("efs-google-cloud-us")
          .providerConfig(GcpExternalKeyConfig.builder()
              .keyName("projects/KEY_PROJECT_ID/locations/LOCATION/keyRings/KEY_RING/cryptoKeys/KEY")
              .build())
          .build();
      var externalKey = client.organization().externalKeys().create(params);

      IO.println(externalKey.id());
  }
  ```

  ```php PHP
  use Anthropic\Organization\ExternalKeys\GCPExternalKeyConfig;

  $client = new Client();

  $externalKey = $client->organization->externalKeys->create(
      displayName: 'efs-google-cloud-us',
      providerConfig: GCPExternalKeyConfig::with(
          keyName: 'projects/KEY_PROJECT_ID/locations/LOCATION/keyRings/KEY_RING/cryptoKeys/KEY',
      ),
  );

  echo $externalKey->id, PHP_EOL;
  ```

  ```ruby Ruby
  client = Anthropic::Client.new

  external_key = client.organization.external_keys.create(
    display_name: "efs-google-cloud-us",
    provider_config: {
      type: :gcp,
      key_name: "projects/KEY_PROJECT_ID/locations/LOCATION/keyRings/KEY_RING/cryptoKeys/KEY"
    }
  )

  puts external_key.id
  ```

  ```rust Rust
  // cargo add anthropic --features admin
  use anthropic::{
      Client,
      types::organization::external_keys::{ExternalKeyCreateParams, GcpExternalKeyConfig},
  };

  #[tokio::main]
  async fn main() -> anthropic::Result<()> {
      let client = Client::from_env()?;

      let key_name = "projects/KEY_PROJECT_ID/locations/LOCATION/keyRings/KEY_RING/cryptoKeys/KEY";
      let params = ExternalKeyCreateParams::new(GcpExternalKeyConfig::new(key_name))
          .display_name("efs-google-cloud-us");
      let external_key = client.organization().external_keys().create(params).await?;

      println!("{}", external_key.id);
      Ok(())
  }
  ```
</CodeGroup>

### Save your buckets and keys

Tell Anthropic which buckets and keys to use with the [data controls API](https://platform.claude.com/docs/en/api/beta/organization/providers/google/projects/data_controls). The call takes three things:

* **Project:** The number of the project that calls Claude.
* **Buckets:** Each region’s bucket name and project number, from Terraform’s output.
* **Key:** Your key’s ID for each region. If you didn’t create one, leave out the customer-managed encryption key (CMEK) settings.

<CodeGroup>
  ```bash cURL
  curl "https://api.anthropic.com/v1/organizations/providers/google/projects/123456789012/data_controls" \
    -H "Authorization: Bearer $ANTHROPIC_AUTH_TOKEN" \
    -H "anthropic-version: 2026-10-21" \
    -H "anthropic-beta: google-managed-data-controls-2026-09-01" \
    -H "content-type: application/json" \
    -d '{
      "cmek": {
        "type": "enabled",
        "external_key_ids": {"us": "ekey_011CZkZFr7KpXc4nMgSvQh3w"}
      },
      "storage": {
        "type": "enabled",
        "buckets": {
          "us": {
            "project_number": "BUCKET_PROJECT_NUMBER",
            "bucket_name": "YOUR_BUCKET_US"
          }
        }
      }
    }'
  ```

  ```bash CLI
  ant beta:organization:providers:google:projects:data-controls update \
    --project-number 123456789012 <<YAML
  cmek:
    type: enabled
    external_key_ids:
      us: ekey_011CZkZFr7KpXc4nMgSvQh3w
  storage:
    type: enabled
    buckets:
      us:
        project_number: "BUCKET_PROJECT_NUMBER"
        bucket_name: YOUR_BUCKET_US
  YAML
  ```

  ```python Python
  project_number = "123456789012"

  client = anthropic.Anthropic()

  controls = client.beta.organization.providers.google.projects.data_controls.update(
      project_number,
      cmek={
          "type": "enabled",
          "external_key_ids": {"us": "ekey_011CZkZFr7KpXc4nMgSvQh3w"},
      },
      storage={
          "type": "enabled",
          "buckets": {
              "us": {
                  "project_number": "BUCKET_PROJECT_NUMBER",
                  "bucket_name": "YOUR_BUCKET_US",
              },
          },
      },
  )

  print(controls)
  ```

  ```typescript TypeScript
  const projectNumber = "123456789012";

  const client = new Anthropic();

  const controls = await client.beta.organization.providers.google.projects.dataControls.update(
    projectNumber,
    {
      cmek: { type: "enabled", external_key_ids: { us: "ekey_011CZkZFr7KpXc4nMgSvQh3w" } },
      storage: {
        type: "enabled",
        buckets: {
          us: { project_number: "BUCKET_PROJECT_NUMBER", bucket_name: "YOUR_BUCKET_US" }
        }
      }
    }
  );

  console.log(JSON.stringify(controls, null, 2));
  ```

  ```csharp C#
  using Anthropic.Models.Beta.Organization.Providers.Google.Projects.DataControls;

  var projectNumber = "123456789012";

  AnthropicClient client = new();

  var controls = await client.Beta.Organization.Providers.Google.Projects.DataControls.Update(
      projectNumber,
      new()
      {
          Cmek = new BetaGoogleManagedProjectCmekEnabledParams
          {
              ExternalKeyIds = new Dictionary<string, string?> { ["us"] = "ekey_011CZkZFr7KpXc4nMgSvQh3w" },
          },
          Storage = new BetaGoogleManagedProjectStorageEnabledParams
          {
              Buckets = new Dictionary<string, BetaGoogleManagedProjectBucketReference?>
              {
                  ["us"] = new()
                  {
                      ProjectNumber = "BUCKET_PROJECT_NUMBER",
                      BucketName = "YOUR_BUCKET_US",
                  },
              },
          },
      }
  );

  Console.WriteLine(controls);
  ```

  ```go Go
  projectNumber := "123456789012"

  client := anthropic.NewClient()

  controls, err := client.Beta.Organization.Providers.Google.Projects.DataControls.Update(
  	context.Background(),
  	projectNumber,
  	anthropic.BetaOrganizationProviderGoogleProjectDataControlUpdateParams{
  		CMEK: anthropic.BetaGoogleManagedProjectCMEKControlParamsUnion{
  			OfEnabled: &anthropic.BetaGoogleManagedProjectCMEKEnabledParams{
  				ExternalKeyIDs: map[string]string{"us": "ekey_011CZkZFr7KpXc4nMgSvQh3w"},
  			},
  		},
  		Storage: anthropic.BetaGoogleManagedProjectStorageControlParamsUnion{
  			OfEnabled: &anthropic.BetaGoogleManagedProjectStorageEnabledParams{
  				Buckets: map[string]anthropic.BetaGoogleManagedProjectBucketReferenceParam{
  					"us": {ProjectNumber: "BUCKET_PROJECT_NUMBER", BucketName: "YOUR_BUCKET_US"},
  				},
  			},
  		},
  	},
  )
  if err != nil {
  	log.Fatal(err)
  }

  fmt.Println(controls.RawJSON())
  ```

  ```java Java
  import com.anthropic.core.JsonValue;
  import com.anthropic.models.beta.organization.providers.google.projects.datacontrols.BetaGoogleManagedProjectCmekEnabledParams;
  import com.anthropic.models.beta.organization.providers.google.projects.datacontrols.BetaGoogleManagedProjectStorageEnabledParams;
  import com.anthropic.models.beta.organization.providers.google.projects.datacontrols.DataControlUpdateParams;

  void main() {
      var projectNumber = "123456789012";

      AnthropicClient client = AnthropicOkHttpClient.fromEnv();

      var keys = BetaGoogleManagedProjectCmekEnabledParams.ExternalKeyIds.builder()
          .putAdditionalProperty("us", JsonValue.from("ekey_011CZkZFr7KpXc4nMgSvQh3w"))
          .build();
      var buckets = BetaGoogleManagedProjectStorageEnabledParams.Buckets.builder()
          .putAdditionalProperty("us", JsonValue.from(Map.of(
              "project_number", "BUCKET_PROJECT_NUMBER",
              "bucket_name", "YOUR_BUCKET_US")))
          .build();
      var params = DataControlUpdateParams.builder()
          .cmek(BetaGoogleManagedProjectCmekEnabledParams.builder()
              .externalKeyIds(keys)
              .build())
          .storage(BetaGoogleManagedProjectStorageEnabledParams.builder()
              .buckets(buckets)
              .build())
          .build();
      var controls = client.beta().organization().providers().google().projects()
          .dataControls().update(projectNumber, params);

      IO.println(controls);
  }
  ```

  ```php PHP
  use Anthropic\Beta\Organization\Providers\Google\Projects\DataControls\BetaGoogleManagedProjectBucketReference;
  use Anthropic\Beta\Organization\Providers\Google\Projects\DataControls\BetaGoogleManagedProjectCMEKEnabledParams;
  use Anthropic\Beta\Organization\Providers\Google\Projects\DataControls\BetaGoogleManagedProjectStorageEnabledParams;

  $projectNumber = '123456789012';

  $client = new Client();

  $controls = $client->beta->organization->providers->google->projects->dataControls->update(
      $projectNumber,
      cmek: BetaGoogleManagedProjectCMEKEnabledParams::with(
          externalKeyIDs: ['us' => 'ekey_011CZkZFr7KpXc4nMgSvQh3w'],
      ),
      storage: BetaGoogleManagedProjectStorageEnabledParams::with(
          buckets: [
              'us' => BetaGoogleManagedProjectBucketReference::with(
                  projectNumber: 'BUCKET_PROJECT_NUMBER',
                  bucketName: 'YOUR_BUCKET_US',
              ),
          ],
      ),
  );

  echo json_encode($controls, JSON_PRETTY_PRINT), PHP_EOL;
  ```

  ```ruby Ruby
  project_number = "123456789012"

  client = Anthropic::Client.new

  controls = client.beta.organization.providers.google.projects.data_controls.update(
    project_number,
    cmek: { type: :enabled, external_key_ids: { us: "ekey_011CZkZFr7KpXc4nMgSvQh3w" } },
    storage: {
      type: :enabled,
      buckets: {
        us: { project_number: "BUCKET_PROJECT_NUMBER", bucket_name: "YOUR_BUCKET_US" }
      }
    }
  )

  puts controls
  ```

  ```rust Rust
  // cargo add anthropic --features admin
  use anthropic::{
      Client,
      types::beta::organization::providers::google::projects::data_controls::{
          BetaGoogleManagedProjectBucketReference, BetaGoogleManagedProjectCmekEnabledParams,
          BetaGoogleManagedProjectStorageEnabledParams, DataControlUpdateParams,
      },
  };

  #[tokio::main]
  async fn main() -> anthropic::Result<()> {
      let project_number = "123456789012";

      let client = Client::from_env()?;

      let cmek = BetaGoogleManagedProjectCmekEnabledParams::new()
          .external_key_ids([("us", "ekey_011CZkZFr7KpXc4nMgSvQh3w")]);
      let bucket = BetaGoogleManagedProjectBucketReference::builder()
          .project_number("BUCKET_PROJECT_NUMBER")
          .bucket_name("YOUR_BUCKET_US")
          .build();
      let storage = BetaGoogleManagedProjectStorageEnabledParams::new().buckets([("us", bucket)]);
      let params = DataControlUpdateParams::new(project_number)
          .cmek(cmek)
          .storage(storage);

      let projects = client.beta().organization().providers().google().projects();
      let controls = projects.data_controls().update(params).await?;

      println!("{controls:#?}");
      Ok(())
  }
  ```
</CodeGroup>

Anthropic then checks each bucket and key, which usually takes about half an hour. Retrieve the settings until each has the status `active`. If a check fails, fix what the response names and save the settings again.

<CodeGroup>
  ```bash cURL
  curl "https://api.anthropic.com/v1/organizations/providers/google/projects/123456789012/data_controls" \
    -H "Authorization: Bearer $ANTHROPIC_AUTH_TOKEN" \
    -H "anthropic-version: 2026-10-21" \
    -H "anthropic-beta: google-managed-data-controls-2026-09-01"
  ```

  ```bash CLI
  ant beta:organization:providers:google:projects:data-controls retrieve \
    --project-number 123456789012
  ```

  ```python Python
  project_number = "123456789012"

  client = anthropic.Anthropic()

  controls = client.beta.organization.providers.google.projects.data_controls.retrieve(
      project_number
  )

  print(controls)
  ```

  ```typescript TypeScript
  const projectNumber = "123456789012";

  const client = new Anthropic();

  const controls =
    await client.beta.organization.providers.google.projects.dataControls.retrieve(
      projectNumber
    );

  console.log(JSON.stringify(controls, null, 2));
  ```

  ```csharp C#
  var projectNumber = "123456789012";

  AnthropicClient client = new();

  var controls = await client.Beta.Organization.Providers.Google.Projects.DataControls.Retrieve(
      projectNumber
  );

  Console.WriteLine(controls);
  ```

  ```go Go
  projectNumber := "123456789012"

  client := anthropic.NewClient()

  controls, err := client.Beta.Organization.Providers.Google.Projects.DataControls.Get(
  	context.Background(),
  	projectNumber,
  	anthropic.BetaOrganizationProviderGoogleProjectDataControlGetParams{},
  )
  if err != nil {
  	log.Fatal(err)
  }

  fmt.Println(controls.RawJSON())
  ```

  ```java Java
  void main() {
      var projectNumber = "123456789012";

      AnthropicClient client = AnthropicOkHttpClient.fromEnv();

      var controls = client.beta().organization().providers().google().projects()
          .dataControls().retrieve(projectNumber);

      IO.println(controls);
  }
  ```

  ```php PHP
  $projectNumber = '123456789012';

  $client = new Client();

  $controls = $client->beta->organization->providers->google->projects->dataControls->retrieve(
      $projectNumber,
  );

  echo json_encode($controls, JSON_PRETTY_PRINT), PHP_EOL;
  ```

  ```ruby Ruby
  project_number = "123456789012"

  client = Anthropic::Client.new

  controls = client.beta.organization.providers.google.projects.data_controls.retrieve(
    project_number
  )

  puts controls
  ```

  ```rust Rust
  // cargo add anthropic --features admin
  let project_number = "123456789012";

  let client = Client::from_env()?;

  let projects = client.beta().organization().providers().google().projects();
  let controls = projects.data_controls().retrieve(project_number).await?;

  println!("{controls:#?}");
  ```
</CodeGroup>

## 3. Turn on EFS

With your storage active, check two Google settings and enroll the project.

### Turn off Google’s data retention and sharing settings

<Warning>
  Google’s data retention and data sharing settings must be off for Claude models in every project you linked. Otherwise, Anthropic can retain that project’s requests outside your bucket.
</Warning>

If your projects are new, skip this section, because both settings start off.

If you use the [Cyber Verification Program](https://platform.claude.com/docs/en/manage-claude/enterprise-frontier-safeguards/cyber-verification-program#agent-platform), ask your account team before you change either setting.

This command turns both off for one model. Run it for each project, model, and endpoint where either is on, with that endpoint’s `HOST` and `LOCATION`, such as `aiplatform.us.rep.googleapis.com` and `us`:

```bash
curl "https://HOST/v1beta1/projects/PROJECT_ID/locations/LOCATION/publishers/anthropic/models/MODEL:setPublisherModelConfig" \
  -H "Authorization: Bearer $(gcloud auth print-access-token)" \
  -H "content-type: application/json" \
  -d '{
    "publisherModelConfig": {
      "claudeFeatureConfig": {"advancedAiEnabled": false},
      "dataSharingEnabledProvider": "MODEL_PROVIDER_UNSPECIFIED"
    },
    "updateMask": "claudeFeatureConfig.advancedAiEnabled,dataSharingEnabledProvider"
  }'
```

### Enroll your project

For the project that calls Claude, turn on EFS with Anthropic and then with Google:

1. In the Verification Portal, open **Enterprise Frontier Safeguards** under **Programs**. Under **Google Cloud projects**, turn on your project. If it isn’t listed, ask your account team.
2. Ask your Anthropic account team to have Google enroll your project in EFS.
3. Once that team confirms, turn on the `aiplatform.googleapis.com` service and enable the models you’ll use in Model Garden.
4. Wait 15 minutes before you send requests.

## 4. Onboard an end customer

These steps are for a new end customer who uses your product and your bucket. For anyone else, read [Special cases](https://platform.claude.com/docs/en/manage-claude/enterprise-frontier-safeguards/platforms-claude-on-google-cloud#special-cases) first.

Before the first end customer, unset `ANTHROPIC_AUTH_TOKEN` and [leave the admin profile](https://platform.claude.com/docs/en/cli-sdks-libraries/cli/authentication#admin-access). Then, [sign in with the CLI](https://platform.claude.com/docs/en/cli-sdks-libraries/cli/authentication) to your default workspace or use another [credential for onboarding calls](https://platform.claude.com/docs/en/manage-claude/enterprise-frontier-safeguards/platforms-workspace-rules#credentials).

### Check that they’re eligible

[Download Anthropic’s eligibility list](https://platform.claude.com/docs/en/manage-claude/user-profiles/check-eligibility#download-with-the-api) and [match the end customer against it](https://platform.claude.com/docs/en/manage-claude/user-profiles/check-eligibility#match-your-end-customers). Keep the list’s ID, which starts with `elst_`. If they aren’t on the list, ask your account team.

Most linked pages are written for Claude Platform, where a workspace separates EFS traffic from other traffic. Here, your Google Cloud project separates them.

### Create their user profile

The following call creates the profile and marks it as eligible, as [Create and mark the user profile](https://platform.claude.com/docs/en/manage-claude/enterprise-frontier-safeguards/platforms-onboard#mark-eligible) describes. Pass the list’s ID and your [default workspace’s ID](https://platform.claude.com/docs/en/manage-claude/workspaces#how-workspaces-work).

<CodeGroup>
  <CodeGroupItem>
    This sample gets an access token from [CLI sign-in](https://platform.claude.com/docs/en/cli-sdks-libraries/cli/authentication). A workload sends its [federation token](https://platform.claude.com/docs/en/manage-claude/workload-identity-federation#authenticate-from-your-workload) instead.

    ```bash cURL
    curl https://api.anthropic.com/v1/user_profiles \
      -H "Authorization: Bearer $(ant auth print-credentials --access-token)" \
      -H "anthropic-version: 2026-10-21" \
      -H "anthropic-beta: platform-efs-attestation-2026-11-05" \
      -H "anthropic-workspace-id: wrkspc_01JwQvzr7rXLA5AGx3HKfFUJ" \
      -H "content-type: application/json" \
      -d '{
        "name": "Example Co",
        "policy_attestations": {
          "efs_edc_20261119": {"type": "list", "eligibility_list_id": "elst_011CZkZEw1jJdr7oATSiWoB2"}
        }
      }'
    ```
  </CodeGroupItem>

  ```bash CLI
  ant beta:user-profiles create \
    --name "Example Co" \
    --workspace-id wrkspc_01JwQvzr7rXLA5AGx3HKfFUJ \
    --beta platform-efs-attestation-2026-11-05 <<YAML
  policy_attestations:
    efs_edc_20261119:
      type: list
      eligibility_list_id: elst_011CZkZEw1jJdr7oATSiWoB2
  YAML
  ```

  ```python Python
  workspace_id = "wrkspc_01JwQvzr7rXLA5AGx3HKfFUJ"

  client = anthropic.Anthropic()

  profile = client.beta.user_profiles.create(
      name="Example Co",
      policy_attestations={
          "efs_edc_20261119": {
              "type": "list",
              "eligibility_list_id": "elst_011CZkZEw1jJdr7oATSiWoB2",
          },
      },
      workspace_id=workspace_id,
      betas=["platform-efs-attestation-2026-11-05"],
  )

  print(profile.id)
  ```

  ```typescript TypeScript
  const workspaceId = "wrkspc_01JwQvzr7rXLA5AGx3HKfFUJ";

  const client = new Anthropic();

  const profile = await client.beta.userProfiles.create({
    name: "Example Co",
    policy_attestations: {
      efs_edc_20261119: { type: "list", eligibility_list_id: "elst_011CZkZEw1jJdr7oATSiWoB2" }
    },
    workspace_id: workspaceId,
    betas: ["platform-efs-attestation-2026-11-05"]
  });

  console.log(profile.id);
  ```

  ```csharp C#
  using Anthropic.Models.Beta.UserProfiles;

  var workspaceId = "wrkspc_01JwQvzr7rXLA5AGx3HKfFUJ";

  AnthropicClient client = new();

  var profile = await client.Beta.UserProfiles.Create(new()
  {
      Name = "Example Co",
      PolicyAttestations = new Dictionary<string, BetaUserProfilePolicyAttestationParams?>
      {
          ["efs_edc_20261119"] = new BetaUserProfilePolicyAttestationListMatch("elst_011CZkZEw1jJdr7oATSiWoB2"),
      },
      WorkspaceID = workspaceId,
      Betas = ["platform-efs-attestation-2026-11-05"],
  });

  Console.WriteLine(profile.ID);
  ```

  ```go Go
  workspaceID := "wrkspc_01JwQvzr7rXLA5AGx3HKfFUJ"

  client := anthropic.NewClient()

  profile, err := client.Beta.UserProfiles.New(
  	context.Background(),
  	anthropic.BetaUserProfileNewParams{
  		Name: anthropic.String("Example Co"),
  		PolicyAttestations: map[string]anthropic.BetaUserProfilePolicyAttestationParamsUnion{
  			"efs_edc_20261119": anthropic.BetaUserProfilePolicyAttestationParamsOfList("elst_011CZkZEw1jJdr7oATSiWoB2"),
  		},
  		WorkspaceID: anthropic.String(workspaceID),
  		Betas:       []anthropic.AnthropicBeta{"platform-efs-attestation-2026-11-05"},
  	},
  )
  if err != nil {
  	log.Fatal(err)
  }

  fmt.Println(profile.ID)
  ```

  ```java Java
  import com.anthropic.core.JsonValue;
  import com.anthropic.models.beta.userprofiles.UserProfileCreateParams;

  void main() {
      var workspaceId = "wrkspc_01JwQvzr7rXLA5AGx3HKfFUJ";

      AnthropicClient client = AnthropicOkHttpClient.fromEnv();

      var attestations = UserProfileCreateParams.PolicyAttestations.builder()
          .putAdditionalProperty("efs_edc_20261119", JsonValue.from(Map.of(
              "type", "list",
              "eligibility_list_id", "elst_011CZkZEw1jJdr7oATSiWoB2")))
          .build();
      var params = UserProfileCreateParams.builder()
          .name("Example Co")
          .policyAttestations(attestations)
          .workspaceId(workspaceId)
          .addBeta("platform-efs-attestation-2026-11-05")
          .build();
      var profile = client.beta().userProfiles().create(params);

      IO.println(profile.id());
  }
  ```

  ```php PHP
  use Anthropic\Beta\UserProfiles\BetaUserProfilePolicyAttestationListMatch;

  $workspaceId = 'wrkspc_01JwQvzr7rXLA5AGx3HKfFUJ';

  $client = new Client();

  $profile = $client->beta->userProfiles->create(
      name: 'Example Co',
      policyAttestations: [
          'efs_edc_20261119' => BetaUserProfilePolicyAttestationListMatch::with(
              eligibilityListID: 'elst_011CZkZEw1jJdr7oATSiWoB2',
          ),
      ],
      workspaceID: $workspaceId,
      betas: ['platform-efs-attestation-2026-11-05'],
  );

  echo $profile->id, PHP_EOL;
  ```

  ```ruby Ruby
  workspace_id = "wrkspc_01JwQvzr7rXLA5AGx3HKfFUJ"

  client = Anthropic::Client.new

  profile = client.beta.user_profiles.create(
    name: "Example Co",
    policy_attestations: {
      efs_edc_20261119: { type: :list, eligibility_list_id: "elst_011CZkZEw1jJdr7oATSiWoB2" }
    },
    workspace_id: workspace_id,
    betas: ["platform-efs-attestation-2026-11-05"]
  )

  puts profile.id
  ```

  ```rust Rust
  use anthropic::{
      Client,
      types::beta::{
          AnthropicBeta,
          user_profiles::{BetaUserProfilePolicyAttestationParams, UserProfileCreateParams},
      },
  };

  #[tokio::main]
  async fn main() -> anthropic::Result<()> {
      let workspace_id = "wrkspc_01JwQvzr7rXLA5AGx3HKfFUJ";

      let client = Client::from_env()?;

      let attestation = BetaUserProfilePolicyAttestationParams::list("elst_011CZkZEw1jJdr7oATSiWoB2");
      let params = UserProfileCreateParams::new()
          .name("Example Co")
          .policy_attestations([("efs_edc_20261119", attestation)])
          .workspace_id(workspace_id)
          .add_beta(AnthropicBeta::PlatformEfsAttestation2026_11_05);
      let profile = client.beta().user_profiles().create(params).await?;

      println!("{}", profile.id);
      Ok(())
  }
  ```
</CodeGroup>

### Check their status

Store the profile’s ID, which starts with `uprof_`, as `PROFILE_ID`. Before you send requests, retrieve the profile and check that `programs.efs.status` (csharp, go: `Programs.Efs.Status`) is `active`:

<CodeGroup>
  ```bash cURL
  curl "https://api.anthropic.com/v1/user_profiles/$PROFILE_ID" \
    -H "Authorization: Bearer $(ant auth print-credentials --access-token)" \
    -H "anthropic-version: 2026-10-21"
  ```

  ```bash CLI
  ant user-profiles retrieve --user-profile-id "$PROFILE_ID"
  ```

  ```python Python
  client = anthropic.Anthropic()

  profile = client.user_profiles.retrieve(profile_id)

  print(profile.programs)
  ```

  ```typescript TypeScript
  const client = new Anthropic();

  const profile = await client.userProfiles.retrieve(profileId);

  console.log(profile.programs);
  ```

  ```csharp C#
  AnthropicClient client = new();

  var profile = await client.UserProfiles.Retrieve(profileId);

  Console.WriteLine(profile.Programs);
  ```

  ```go Go
  client := anthropic.NewClient()

  profile, err := client.UserProfiles.Get(
  	context.Background(),
  	profileID,
  	anthropic.UserProfileGetParams{},
  )
  if err != nil {
  	log.Fatal(err)
  }

  fmt.Println(profile.Programs.RawJSON())
  ```

  ```java Java
  AnthropicClient client = AnthropicOkHttpClient.fromEnv();

  var profile = client.userProfiles().retrieve(profileId);

  IO.println(profile.programs());
  ```

  ```php PHP
  $client = new Client();

  $profile = $client->userProfiles->retrieve($profileId);

  echo json_encode($profile->programs, JSON_PRETTY_PRINT), PHP_EOL;
  ```

  ```ruby Ruby
  client = Anthropic::Client.new

  profile = client.user_profiles.retrieve(profile_id)

  puts profile.programs
  ```

  ```rust Rust
  let client = Client::from_env()?;

  let profile = client.user_profiles().retrieve(&profile_id).await?;

  println!("{:#?}", profile.programs);
  ```
</CodeGroup>

If the status is `pending`, check again later. If it’s `rejected`, that end customer can’t use EFS. For each status, see [Wait for Anthropic’s approval](https://platform.claude.com/docs/en/manage-claude/enterprise-frontier-safeguards/platforms-onboard#check-status).

### Send their requests

Send the profile’s ID in the `anthropic-user-profile-id` header, which the SDK sets from a parameter. If you forward end customers’ headers, overwrite this one.

If you use the SDK, [install its Google Cloud support](https://platform.claude.com/docs/en/build-with-claude/claude-models-on-google-cloud/google-managed#install-an-sdk-for-accessing-vertex-ai) first. Use your project ID and an endpoint in a region where you saved a bucket, such as `us`. Make the first request a test, and [check that it reaches your bucket](https://platform.claude.com/docs/en/manage-claude/enterprise-frontier-safeguards/platforms-claude-on-google-cloud#verify) before you send real traffic.

<CodeGroup exclude="shell:CLI">
  ```bash cURL
  curl "https://aiplatform.us.rep.googleapis.com/v1/projects/my-project/locations/us/publishers/anthropic/models/claude-fable-5-2:rawPredict" \
    -H "Authorization: Bearer $(gcloud auth print-access-token)" \
    -H "anthropic-user-profile-id: uprof_011CZkZCu8hGbp5mYRQgUmz9" \
    -H "content-type: application/json" \
    -d '{
      "anthropic_version": "2026-10-21",
      "max_tokens": 256,
      "messages": [{"role": "user", "content": "Hello"}]
    }'
  ```

  <CodeGroupItem language="CLI">
    The `ant` CLI doesn’t support Claude Models on Google Cloud (Google managed).
  </CodeGroupItem>

  ```python Python
  from anthropic import AnthropicVertex

  project_id = "my-project"
  profile_id = "uprof_011CZkZCu8hGbp5mYRQgUmz9"

  client = AnthropicVertex(project_id=project_id, region="us")

  message = client.messages.create(
      model="claude-fable-5-2",
      max_tokens=256,
      messages=[{"role": "user", "content": "Hello"}],
      user_profile_id=profile_id,
  )

  print(message)
  ```

  ```typescript TypeScript
  import { AnthropicVertex } from "@anthropic-ai/vertex-sdk";

  const projectId = "my-project";
  const profileId = "uprof_011CZkZCu8hGbp5mYRQgUmz9";

  const client = new AnthropicVertex({ projectId, region: "us" });

  const message = await client.messages.create({
    model: "claude-fable-5-2",
    max_tokens: 256,
    messages: [{ role: "user", content: "Hello" }],
    user_profile_id: profileId
  });

  console.log(message);
  ```

  ```csharp C#
  using Anthropic.Models.Messages;
  using Anthropic.Vertex;

  var projectId = "my-project";
  var profileId = "uprof_011CZkZCu8hGbp5mYRQgUmz9";

  AnthropicVertexClient client = new(new AnthropicVertexCredentials("us", projectId));

  var message = await client.Messages.Create(new()
  {
      Model = Model.ClaudeFable5_2,
      MaxTokens = 256,
      Messages = [new UserMessageParam { Content = "Hello" }],
      UserProfileID = profileId,
  });

  Console.WriteLine(message);
  ```

  ```go Go
  import (
  	"context"
  	"fmt"
  	"log"

  	"github.com/anthropics/anthropic-sdk-go/v2"
  	"github.com/anthropics/anthropic-sdk-go/v2/vertex"
  )

  func main() {
  	projectID := "my-project"
  	profileID := "uprof_011CZkZCu8hGbp5mYRQgUmz9"

  	client := anthropic.NewClient(
  		vertex.WithGoogleAuth(context.Background(), "us", projectID),
  	)

  	message, err := client.Messages.New(context.Background(), anthropic.MessageNewParams{
  		Model:     anthropic.ModelClaudeFable5_2,
  		MaxTokens: 256,
  		Messages: []anthropic.MessageParam{
  			anthropic.NewUserMessage(anthropic.NewTextBlock("Hello")),
  		},
  		UserProfileID: anthropic.String(profileID),
  	})
  	if err != nil {
  		log.Fatal(err)
  	}

  	fmt.Println(message.RawJSON())
  }
  ```

  ```java Java
  import com.anthropic.models.messages.MessageCreateParams;
  import com.anthropic.models.messages.Model;
  import com.anthropic.vertex.backends.VertexBackend;
  import com.google.auth.oauth2.GoogleCredentials;

  void main() throws IOException {
      var projectId = "my-project";
      var profileId = "uprof_011CZkZCu8hGbp5mYRQgUmz9";

      AnthropicClient client = AnthropicOkHttpClient.builder()
          .backend(VertexBackend.builder()
              .googleCredentials(GoogleCredentials.getApplicationDefault()
                  .createScoped("https://www.googleapis.com/auth/cloud-platform"))
              .region("us")
              .project(projectId)
              .build())
          .build();

      var params = MessageCreateParams.builder()
          .model(Model.CLAUDE_FABLE_5_2)
          .maxTokens(256)
          .addUserMessage("Hello")
          .userProfileId(profileId)
          .build();
      var message = client.messages().create(params);

      IO.println(message);
  }
  ```

  ```php PHP
  use Anthropic\Messages\Model;
  use Anthropic\Vertex\Client;

  $projectId = 'my-project';
  $profileId = 'uprof_011CZkZCu8hGbp5mYRQgUmz9';

  $client = Client::fromEnvironment(region: 'us', projectId: $projectId);

  $message = $client->messages->create(
      model: Model::CLAUDE_FABLE_5_2,
      maxTokens: 256,
      messages: [['role' => 'user', 'content' => 'Hello']],
      userProfileID: $profileId,
  );

  echo json_encode($message, JSON_PRETTY_PRINT), PHP_EOL;
  ```

  ```ruby Ruby
  project_id = "my-project"
  profile_id = "uprof_011CZkZCu8hGbp5mYRQgUmz9"

  client = Anthropic::VertexClient.new(region: "us", project_id: project_id)

  message = client.messages.create(
    model: Anthropic::Model::CLAUDE_FABLE_5_2,
    max_tokens: 256,
    messages: [{ role: :user, content: "Hello" }],
    user_profile_id: profile_id
  )

  puts message
  ```

  ```rust Rust
  // cargo add anthropic --features vertex
  use anthropic::{
      platforms::vertex,
      types::messages::{MessageCreateParams, MessageParam, Model},
  };

  #[tokio::main]
  async fn main() -> anthropic::Result<()> {
      let project_id = "my-project";
      let profile_id = "uprof_011CZkZCu8hGbp5mYRQgUmz9";

      let client = vertex::ClientBuilder::from_env()
          .region("us")
          .project(project_id)
          .build()?;

      let messages = [MessageParam::user("Hello")];
      let params = MessageCreateParams::builder()
          .model(Model::ClaudeFable5_2)
          .max_tokens(256)
          .messages(messages)
          .user_profile_id(profile_id)
          .build();
      let message = client.messages().create(params).await?;

      println!("{message:#?}");
      Ok(())
  }
  ```
</CodeGroup>

## Verify

Within a few minutes of your test request, a new file should appear in your bucket:

```bash
gcloud storage ls --long --recursive gs://YOUR_BUCKET_US/slab/
```

### If the request fails

Check the error:

* **`storage_bucket_required`:** Check that the region’s bucket is active and that you [turned on EFS for the project](https://platform.claude.com/docs/en/manage-claude/enterprise-frontier-safeguards/platforms-claude-on-google-cloud#turn-on-efs).
* **`storage_not_approved`:** Check that the request names an active profile. A new profile can take a minute or more to reach Google Cloud.

## Review Safety Cases

When automated review finds possible misuse, a [Safety Case](https://platform.claude.com/docs/en/manage-claude/enterprise-frontier-safeguards/flagged-cases) appears in `gs://YOUR_BUCKET/review-cases/`. Respond within 7 calendar days, or [Anthropic may take action](https://platform.claude.com/docs/en/manage-claude/enterprise-frontier-safeguards/flagged-cases#enforcement). To respond:

1. [Investigate the Safety Case](https://platform.claude.com/docs/en/manage-claude/enterprise-frontier-safeguards/flagged-cases#investigate).
2. Save a [response file](https://platform.claude.com/docs/en/manage-claude/enterprise-frontier-safeguards/safety-case-files#response-file) in the same bucket, at `gs://YOUR_BUCKET/review-responses/CASE_ID.json`, where `CASE_ID` is the Safety Case’s `id`.

Claude Models on Google Cloud (Google managed) differs from the linked pages in three ways:

* The paths are the ones shown here, with no organization ID.
* A Safety Case’s ID is a UUID that doesn’t start with `rvc_`.
* The Safety Cases API isn’t available.

## Keep access working

All end customers in your project share its bucket and key for each region. If either is unavailable, it affects every end customer who uses it, and no one else.

* **Bucket unavailable:** Restore access and tell your account team right away. After a grace period of up to 24 hours, those end customers’ requests to the [models that EFS covers](https://docs.cloud.google.com/gemini/platform/models/partner-models/claude/enterprise-frontier-safeguards) are refused. Records that can’t be written within 72 hours are lost.
* **Key unavailable:** Within about an hour, those end customers’ requests to any Claude model can be refused, until the key works again.

### Replace a bucket or key

<Warning>
  After you replace a key or bucket, [keep the old one working](https://platform.claude.com/docs/en/manage-claude/enterprise-frontier-safeguards/setup-google-cloud-agent-platform#keep-an-old-key-or-bucket-working) until it expires. Anthropic still needs it for the data already stored.
</Warning>

To replace a bucket:

1. Respond to its open Safety Cases and wait until they close.
2. Add a second module block and output to `main.tf` under new names, and [run the Terraform commands again](https://platform.claude.com/docs/en/manage-claude/enterprise-frontier-safeguards/platforms-claude-on-google-cloud#create-buckets).
3. [Set up the new bucket’s notifications](https://platform.claude.com/docs/en/manage-claude/enterprise-frontier-safeguards/platforms-claude-on-google-cloud#set-up-notifications).
4. [Sign in as an admin](https://platform.claude.com/docs/en/manage-claude/enterprise-frontier-safeguards/platforms-claude-on-google-cloud#sign-in) and [save the new bucket](https://platform.claude.com/docs/en/manage-claude/enterprise-frontier-safeguards/platforms-claude-on-google-cloud#save-buckets-and-keys).

To replace a key, [create another key](https://platform.claude.com/docs/en/manage-claude/enterprise-frontier-safeguards/platforms-claude-on-google-cloud#create-key) and save it the same way.

## Special cases

Onboarding changes in these cases:

| Case | What to do |
| ----- | ----- |
| The end customer already has a user profile | [Mark it as eligible](https://platform.claude.com/docs/en/manage-claude/user-profiles/check-eligibility#mark-each-eligible-end-customer) instead of creating one. |
| They [buy API access from you](https://platform.claude.com/docs/en/manage-claude/user-profiles/attribute-requests#decide-who-gets-a-profile) | Create their profile with `access_type` (java, php: `accessType`; csharp, go: `AccessType`) set to `passthrough`. |
| They serve Claude to their own customers | Follow the [customer eligibility rules](https://platform.claude.com/docs/en/manage-claude/enterprise-frontier-safeguards/platforms-eligibility-rules). |
| They need their own bucket | Follow [If an end customer holds the key and bucket](https://platform.claude.com/docs/en/manage-claude/enterprise-frontier-safeguards/platforms-claude-on-google-cloud#end-customer-keys-and-buckets). |
| The people who use your product can’t prompt the model | Follow the [rules for those products](https://platform.claude.com/docs/en/manage-claude/user-profiles/check-eligibility#if-your-end-users-cant-prompt-the-model). |

### If you use domain-restricted sharing or VPC Service Controls

Domain-restricted sharing and VPC Service Controls can block setup. If you use either, talk to your Anthropic account team first. Your Google Cloud account team can help too.

A VPC Service Controls perimeter must allow the EFS service accounts. They’re listed in `cms-setup/accounts.tf` in the [Terraform module](https://platform.claude.com/docs/en/manage-claude/enterprise-frontier-safeguards/platforms-claude-on-google-cloud#get-approved), and in the commands that [link a project](https://platform.claude.com/docs/en/manage-claude/enterprise-frontier-safeguards/platforms-claude-on-google-cloud#link-projects) and [give access to your key](https://platform.claude.com/docs/en/manage-claude/enterprise-frontier-safeguards/platforms-claude-on-google-cloud#create-key).

### If a request shouldn’t use EFS

On the [models that EFS covers](https://docs.cloud.google.com/gemini/platform/models/partner-models/claude/enterprise-frontier-safeguards), your EFS project refuses requests without an active profile. Use other projects for your own traffic and for end customers without EFS.

### If an end customer holds the key and bucket

Ask your account team for the full steps first. You set the key and bucket on the end customer’s user profile with the data controls API, which is in beta. Their Safety Cases go to their bucket.

These rules apply when an end customer holds their own key and bucket:

* **Before you set a key or bucket:** The end customer proves that they own the Google Cloud project that holds it, and Anthropic approves the end customer. Until then, setting it returns a 400 error.
* **Projects that send requests:** Don’t use the project where you saved your bucket. Ask your account team to set up the projects that send the end customer’s Messages API requests. Those projects must have no EFS bucket set, and no other organization can use them for EFS. Otherwise, the requests might fail, or the end customer’s data might never reach their bucket.
* **Project that holds the buckets:** A project can hold EFS buckets for only one organization, and buckets that you set on a profile count as yours. If another organization has had EFS buckets there in the last 33 days, have the end customer use a separate project. That organization might be the end customer’s own or another platform’s.

<Warning>
  After you replace, remove, or turn off a key or bucket through this API, its holder must keep it working in Google Cloud. Anthropic still needs it for the data already stored. [Keep an old key or bucket working](https://platform.claude.com/docs/en/manage-claude/enterprise-frontier-safeguards/setup-google-cloud-agent-platform#keep-an-old-key-or-bucket-working) says for how long.
</Warning>

To update the settings, use the access token of a user or service account that has the admin role in your Anthropic organization. The [API reference](https://platform.claude.com/docs/en/api/beta/user_profiles/providers/google/data_controls) has the calls. If they return a 404 error, ask your account team.

## More on EFS for your customers

<CardGroup cols={2}>
  <Card title="Offer EFS to your customers" icon="shield" href="https://platform.claude.com/docs/en/manage-claude/enterprise-frontier-safeguards/platforms">
    How EFS for your customers works.
  </Card>

  <Card title="Track approval status" icon="sliders" href="https://platform.claude.com/docs/en/manage-claude/enterprise-frontier-safeguards/platforms-manage-customers#respond-to-status-changes">
    Find out when an end customer’s approval changes.
  </Card>

  <Card title="Use the newest eligibility list" icon="list" href="https://platform.claude.com/docs/en/manage-claude/enterprise-frontier-safeguards/platforms-manage-customers#check-for-new-versions">
    What a new version means for your end customers.
  </Card>

  <Card title="End EFS for a customer" icon="lock" href="https://platform.claude.com/docs/en/manage-claude/enterprise-frontier-safeguards/platforms-offboard#remove-a-mark">
    Move their traffic and remove the eligibility mark.
  </Card>
</CardGroup>