---
title: Offer Enterprise Frontier Safeguards to your customers
url: https://platform.claude.com/docs/en/manage-claude/enterprise-frontier-safeguards/platforms
description: If you serve Claude to your own customers, choose how to set up Enterprise Frontier Safeguards for them.
featureMetadata:
  status: beta
  supportedModels:
    - claude-fable-5-2
    - claude-fable-5-1
    - claude-fable-5
    - claude-opus-5-6
    - claude-opus-5-5
    - claude-opus-5
    - claude-sonnet-5-6
    - claude-sonnet-5-5
    - claude-sonnet-5
    - claude-haiku-5-5
    - claude-haiku-4-5-20251001
    - claude-opus-4-8
    - claude-opus-4-7
    - claude-opus-4-6
    - claude-sonnet-4-6
    - claude-opus-4-5-20251101
  supportedPlatforms:
    Claude API: beta
    Amazon Bedrock (bedrock-runtime):
      availability: beta
      note: To start, follow the [setup steps for Amazon Bedrock](https://platform.claude.com/docs/en/manage-claude/enterprise-frontier-safeguards/platforms-amazon-bedrock).
    Claude Platform on AWS: beta
    Claude Models on Google Cloud (Anthropic managed): beta
    Claude Models on Google Cloud (Google managed):
      availability: beta
      note: To start, follow the [setup steps for this platform](https://platform.claude.com/docs/en/manage-claude/enterprise-frontier-safeguards/platforms-claude-on-google-cloud).
---

Imagine that a customer wants [Claude’s most capable models](https://platform.claude.com/docs/en/manage-claude/api-and-data-retention#model-specific-data-retention-requirements) in your product, but their security team asks where safety data is stored and who reviews it. [Enterprise Frontier Safeguards (EFS)](https://platform.claude.com/docs/en/manage-claude/enterprise-frontier-safeguards/overview) lets your eligible customers use [supported models](https://platform.claude.com/docs/en/manage-claude/enterprise-frontier-safeguards/platforms#feature-availability), with their safety data in a bucket that you or they hold. These pages add to the EFS guide and cover what’s different for your customers’ traffic.

<Warning>
  Offering Enterprise Frontier Safeguards to your customers is in beta. It’s available under your agreement with Anthropic, such as the [Commercial Terms of Service](https://www.anthropic.com/legal/commercial-terms) and the [Service Specific Terms](https://www.anthropic.com/legal/service-specific-terms).
</Warning>

## When to use EFS for your customers

Use EFS for your customers when you:

* Serve Claude to customers who want models that [require 30-day data retention](https://platform.claude.com/docs/en/manage-claude/api-and-data-retention#model-specific-data-retention-requirements)
* Serve customers who want to choose who holds their safety data
* Serve customers who want your team or theirs, not Anthropic’s, to review what safety monitoring finds

To use EFS for your own team’s work, [get EFS for your internal organization](https://platform.claude.com/docs/en/manage-claude/enterprise-frontier-safeguards/platforms-internal-organization). If you accepted only the zero data retention (ZDR) terms, not the EFS terms, follow [User profiles](https://platform.claude.com/docs/en/manage-claude/user-profiles) instead.

### Who can offer EFS

Your company needs Anthropic’s approval to offer EFS. To ask about approval, contact your Anthropic account team or, if you don’t have one, the [Anthropic sales team](https://claude.com/contact-sales). If your company isn’t approved to use EFS itself, [apply for EFS](https://platform.claude.com/docs/en/manage-claude/enterprise-frontier-safeguards/apply) first.

On Amazon Bedrock, follow [Offer Enterprise Frontier Safeguards on Amazon Bedrock](https://platform.claude.com/docs/en/manage-claude/enterprise-frontier-safeguards/platforms-amazon-bedrock) to apply and set up EFS.

On Claude Models on Google Cloud (Google managed), follow the [Google Cloud setup steps for platforms](https://platform.claude.com/docs/en/manage-claude/enterprise-frontier-safeguards/platforms-claude-on-google-cloud) instead of this guide’s other setup steps.

On Claude Platform, accepting the terms gives access to EFS only to organizations that [don’t process protected health information (PHI)](https://platform.claude.com/docs/en/manage-claude/enterprise-frontier-safeguards/setup-console#phi). A Business Associate Agreement (BAA) with Anthropic doesn’t change that. With one, EFS is not currently available on Claude Models on Google Cloud (Google managed) or Amazon Bedrock.

If your company has both a Business Associate Agreement (BAA) with Anthropic and Legacy Zero Data Retention (ZDR), [use EFS in a new organization](https://platform.claude.com/docs/en/manage-claude/enterprise-frontier-safeguards/setup-console#baa). Don’t confirm that your current organization is free of PHI, either in the Verification Portal or through your account team.

## How EFS for your customers works

With EFS, a customer’s [Sealed Safety Data](https://platform.claude.com/docs/en/manage-claude/enterprise-frontier-safeguards/customer-owned-storage#what-is-stored) (encrypted copies of prompts and responses) and related metadata go to a bucket that you or the customer holds. Whoever holds the bucket reviews [Safety Cases](https://platform.claude.com/docs/en/manage-claude/enterprise-frontier-safeguards/flagged-cases), which Anthropic may open when automated safety monitoring finds a potential Usage Policy violation.

EFS applies to [every request in a workspace](https://platform.claude.com/docs/en/manage-claude/enterprise-frontier-safeguards/overview#workspace-scope) that has it on, and an optional [customer-managed key](https://platform.claude.com/docs/en/manage-claude/enterprise-frontier-safeguards/customer-managed-keys) encrypts that workspace’s data. One workspace can carry many customers’ requests, so each request carries the ID of a user profile. A user profile is an API record that lets Anthropic tell one customer’s or application’s requests apart from yours and your other customers’.

<Frame>
  ![Requests go to a workspace with EFS on, safety data goes to a bucket, and the bucket holder's team reviews Safety Cases](https://platform.claude.com/docs/images/efs-for-your-customers.svg)

  Two rows show the same flow from left to right. When you hold the key and bucket, requests that each carry a user profile ID go to a workspace with Enterprise Frontier Safeguards (EFS) on, which uses your key if you have one. Sealed Safety Data and Safety Cases go to your bucket, and your team reviews the Safety Cases. When the customer holds the key and bucket, requests with that customer's user profile ID go to their linked workspace with EFS on, which uses their key if they have one. Sealed Safety Data and Safety Cases go to their bucket, and their team reviews the Safety Cases.
</Frame>

<CardGroup cols={1}>
  <Card title="Set up your organization" icon="rocket" href="https://platform.claude.com/docs/en/manage-claude/enterprise-frontier-safeguards/platforms-set-up">
    Accept the terms, connect your bucket, and create your workspaces. You do this once.
  </Card>
</CardGroup>

## Choose your path

Every path starts with that one-time setup, and two questions set the rest.

### Can end users send open-ended prompts and get open-ended output?

The answer affects which customers must be eligible for EFS. To answer, use the test in [Promptable and non-promptable offerings](https://platform.claude.com/docs/en/manage-claude/user-profiles/promptable-offerings#classify-an-offering). Yes means that your offering is promptable.

Not every approved company can offer EFS for a promptable offering. If your offering is promptable and you aren’t sure that your company can, ask Anthropic before you start the setup. [Who can offer EFS](https://platform.claude.com/docs/en/manage-claude/enterprise-frontier-safeguards/platforms#become-a-platform-provider) says whom to contact.

### Who holds the key and bucket?

Anthropic recommends you hold them unless a customer needs [their own bucket and key](https://platform.claude.com/docs/en/manage-claude/enterprise-frontier-safeguards/platforms-customer-bucket). The choice also sets [whom a key or bucket failure affects](https://platform.claude.com/docs/en/manage-claude/enterprise-frontier-safeguards/platforms-customer-bucket#how-it-works) and whether a customer might [see parts of your prompts](https://platform.claude.com/docs/en/manage-claude/enterprise-frontier-safeguards/platforms-customer-bucket#what-your-customer-can-see).

When you hold the bucket, your team reviews Safety Cases as the EFS terms describe. If your team doesn’t respond to a customer’s Safety Cases, Anthropic may suspend that customer’s access or yours.

### Which customers can get EFS

Where customers must be eligible, you [check each customer’s eligibility](https://platform.claude.com/docs/en/manage-claude/enterprise-frontier-safeguards/platforms-onboard#check-eligibility) on your own systems and mark their user profile as eligible. Anthropic then approves or declines it. The [customer eligibility rules](https://platform.claude.com/docs/en/manage-claude/enterprise-frontier-safeguards/platforms-eligibility-rules) cover the special cases.

If Anthropic told you that your customers apply directly, you don’t check or mark them. Each customer holds their own bucket and key. For the steps, see [Onboard a customer who applies to Anthropic](https://platform.claude.com/docs/en/manage-claude/enterprise-frontier-safeguards/platforms-onboard#customers-who-apply).

Customers who aren’t eligible don’t get EFS through you. Their requests go through a [separate workspace](https://platform.claude.com/docs/en/manage-claude/enterprise-frontier-safeguards/platforms-eligibility-rules#customers-without-efs) with EFS off. If your customers serve Claude to customers of their own, those customers can’t get EFS through you.

### Your path

| Your answers | Your path |
| ----- | ----- |
| Yes, and you hold the key and bucket | Each customer must be eligible.<br />[Onboard a customer](https://platform.claude.com/docs/en/manage-claude/enterprise-frontier-safeguards/platforms-onboard). |
| No, and you hold the key and bucket | On Claude Platform, there’s no eligibility check.<br />Use [one user profile for your whole application](https://platform.claude.com/docs/en/manage-claude/enterprise-frontier-safeguards/platforms-whole-application).<br />On a cloud platform, including Claude Platform on AWS, ask your account team first. |
| Either, and the customer holds them | That customer must be eligible.<br />[Onboard the customer](https://platform.claude.com/docs/en/manage-claude/enterprise-frontier-safeguards/platforms-onboard) up to Anthropic’s approval, then [set up the customer’s bucket and key](https://platform.claude.com/docs/en/manage-claude/enterprise-frontier-safeguards/platforms-customer-bucket-set-up). |

## More on EFS for your customers

<CardGroup cols={2}>
  <Card title="Set up your organization" icon="settings" href="https://platform.claude.com/docs/en/manage-claude/enterprise-frontier-safeguards/platforms-set-up">
    Terms, bucket, and workspaces, once.
  </Card>

  <Card title="Troubleshooting" icon="wrench" href="https://platform.claude.com/docs/en/manage-claude/enterprise-frontier-safeguards/platforms-troubleshooting">
    Refused changes, missing controls, and error codes.
  </Card>
</CardGroup>

## Reference

<CardGroup cols={2}>
  <Card title="Workspace and platform rules" icon="sitemap" href="https://platform.claude.com/docs/en/manage-claude/enterprise-frontier-safeguards/platforms-workspace-rules">
    Credentials, Access Transparency, and other platforms.
  </Card>

  <Card title="Status fields and events" icon="book" href="https://platform.claude.com/docs/en/manage-claude/enterprise-frontier-safeguards/platforms-status-fields-and-events">
    Status values, features, and the change event.
  </Card>
</CardGroup>

## Related topics

<CardGroup cols={2}>
  <Card title="Onboard a customer" icon="check" href="https://platform.claude.com/docs/en/manage-claude/enterprise-frontier-safeguards/platforms-onboard">
    Get a customer’s user profile approved.
  </Card>

  <Card title="Customer eligibility rules" icon="list" href="https://platform.claude.com/docs/en/manage-claude/enterprise-frontier-safeguards/platforms-eligibility-rules">
    Approved criteria, marks, and customers without EFS.
  </Card>

  <Card title="Use one user profile for your whole application" icon="fingerprint" href="https://platform.claude.com/docs/en/manage-claude/enterprise-frontier-safeguards/platforms-whole-application">
    For a path with no eligibility check.
  </Card>

  <Card title="Manage customers" icon="sliders" href="https://platform.claude.com/docs/en/manage-claude/enterprise-frontier-safeguards/platforms-manage-customers">
    Approvals, Safety Cases, and failures.
  </Card>

  <Card title="End EFS for a customer" icon="lock" href="https://platform.claude.com/docs/en/manage-claude/enterprise-frontier-safeguards/platforms-offboard">
    Move traffic, remove the mark, or delete the user profile.
  </Card>

  <Card title="Use a customer’s own bucket and key" icon="database" href="https://platform.claude.com/docs/en/manage-claude/enterprise-frontier-safeguards/platforms-customer-bucket">
    When it fits, and what your customer can see.
  </Card>
</CardGroup>

## Availability

Enterprise Frontier Safeguards for customer traffic is in beta on select models.

The main setup steps in this guide are for Claude Platform. On Amazon Bedrock, follow [Offer Enterprise Frontier Safeguards on Amazon Bedrock](https://platform.claude.com/docs/en/manage-claude/enterprise-frontier-safeguards/platforms-amazon-bedrock). On Claude Models on Google Cloud (Anthropic managed) and Claude Platform on AWS, follow [Setup on other platforms](https://platform.claude.com/docs/en/manage-claude/enterprise-frontier-safeguards/platforms-workspace-rules#other-surfaces). On Claude Models on Google Cloud (Google managed), follow the [Google Cloud setup steps for platforms](https://platform.claude.com/docs/en/manage-claude/enterprise-frontier-safeguards/platforms-claude-on-google-cloud). On any other platform where you can offer EFS, contact your cloud provider’s account team.

### API support

#### Claude API, [Claude Models on Google Cloud (Anthropic managed)](https://platform.claude.com/docs/en/build-with-claude/claude-models-on-google-cloud/anthropic-managed)

| API | Status | Models |
| ----- | ----- | ----- |
| [Messages API](https://platform.claude.com/docs/en/build-with-claude/working-with-messages) | Beta | [Claude Fable 5.2](https://platform.claude.com/docs/en/models/fable-5-2/overview), [Claude Fable 5.1](https://platform.claude.com/docs/en/models/fable-5-1/overview), [Claude Fable 5](https://platform.claude.com/docs/en/models/fable-5/overview), [Claude Opus 5.6](https://platform.claude.com/docs/en/models/opus-5-6/overview), [Claude Opus 5.5](https://platform.claude.com/docs/en/models/opus-5-5/overview), [Claude Opus 5](https://platform.claude.com/docs/en/models/opus-5/overview), [Claude Opus 4.8](https://platform.claude.com/docs/en/models/opus-4-8/overview), [Claude Opus 4.7](https://platform.claude.com/docs/en/models/opus-4-7/overview), [Claude Opus 4.6](https://platform.claude.com/docs/en/models/opus-4-6/overview), [Claude Opus 4.5](https://platform.claude.com/docs/en/models/opus-4-5/overview), [Claude Sonnet 5.6](https://platform.claude.com/docs/en/models/sonnet-5-6/overview), [Claude Sonnet 5.5](https://platform.claude.com/docs/en/models/sonnet-5-5/overview), [Claude Sonnet 5](https://platform.claude.com/docs/en/models/sonnet-5/overview), [Claude Sonnet 4.6](https://platform.claude.com/docs/en/models/sonnet-4-6/overview), [Claude Haiku 5.5](https://platform.claude.com/docs/en/models/haiku-5-5/overview), [Claude Haiku 4.5](https://platform.claude.com/docs/en/models/haiku-4-5/overview) |

#### [Amazon Bedrock (bedrock-runtime)](https://platform.claude.com/docs/en/build-with-claude/claude-on-amazon-bedrock-legacy)

| API | Status | Models |
| ----- | ----- | ----- |
| [Messages API](https://platform.claude.com/docs/en/build-with-claude/working-with-messages) | Beta<sup>1</sup> | Claude Fable 5.2, Claude Fable 5.1, Claude Fable 5 |

1. To start, follow the [setup steps for Amazon Bedrock](https://platform.claude.com/docs/en/manage-claude/enterprise-frontier-safeguards/platforms-amazon-bedrock).

#### [Claude Platform on AWS](https://platform.claude.com/docs/en/build-with-claude/claude-platform-on-aws)

| API | Status | Models |
| ----- | ----- | ----- |
| [Messages API](https://platform.claude.com/docs/en/build-with-claude/working-with-messages) | Beta | [All models](https://platform.claude.com/docs/en/models/overview) |

#### [Claude Models on Google Cloud (Google managed)](https://platform.claude.com/docs/en/build-with-claude/claude-models-on-google-cloud/google-managed)

| API | Status | Models |
| ----- | ----- | ----- |
| [Messages API](https://platform.claude.com/docs/en/build-with-claude/working-with-messages) | Beta<sup>1</sup> | Claude Fable 5.2, Claude Fable 5.1, Claude Fable 5 |

1. To start, follow the [setup steps for this platform](https://platform.claude.com/docs/en/manage-claude/enterprise-frontier-safeguards/platforms-claude-on-google-cloud).