---
title: Onboard a customer to Enterprise Frontier Safeguards
url: https://platform.claude.com/docs/en/manage-claude/enterprise-frontier-safeguards/platforms-onboard
description: Check that a customer is eligible, create and mark their user profile, wait for approval, and send their requests.
---

Onboarding asks Anthropic to approve a customer’s [user profile](https://platform.claude.com/docs/en/manage-claude/enterprise-frontier-safeguards/platforms#how-it-works) for [Enterprise Frontier Safeguards (EFS)](https://platform.claude.com/docs/en/manage-claude/enterprise-frontier-safeguards/platforms). Until that approval, Anthropic can refuse the customer’s requests in a workspace with EFS on.

If Anthropic told you that your customers apply directly, you don’t need the eligibility list or the matching script. Follow [Onboard a customer who applies to Anthropic](https://platform.claude.com/docs/en/manage-claude/enterprise-frontier-safeguards/platforms-onboard#customers-who-apply) in place of steps 1–3.

## Prerequisites

You need four things:

* **Setup:** Your organization is [set up to offer EFS](https://platform.claude.com/docs/en/manage-claude/enterprise-frontier-safeguards/platforms-set-up).
* **Eligibility list:** The newest version of [Anthropic’s eligibility list](https://platform.claude.com/docs/en/manage-claude/user-profiles/check-eligibility#download-with-the-api). Download each version once and store its ID. The requests are the same as for zero data retention (ZDR). You get access once you’re approved and have accepted the EFS terms.
* **Matching script:** The script and its instructions, from your Anthropic account team.
* **Credential:** A [credential for onboarding calls](https://platform.claude.com/docs/en/manage-claude/enterprise-frontier-safeguards/platforms-workspace-rules#credentials) from the organization that carries your customers’ traffic, with the [Developer role or higher](https://platform.claude.com/docs/en/manage-claude/user-profiles/attribute-requests#which-role-a-credential-needs).

## 1. Check that the customer is eligible

Only a customer who has a direct agreement with you can be eligible. Treat any other as a [customer without EFS](https://platform.claude.com/docs/en/manage-claude/enterprise-frontier-safeguards/platforms-eligibility-rules#customers-without-efs).

If you have [criteria that Anthropic approved in writing](https://platform.claude.com/docs/en/manage-claude/enterprise-frontier-safeguards/platforms-eligibility-rules#approved-criteria), apply them before the list.

Match the customer against the list on your own systems. Use the matching script, or apply the rules in its instructions with your own tools. The check doesn’t send Anthropic your customer list or any customer’s name.

For a customer with a direct agreement, the match has two outcomes:

* **On the list:** They’re eligible, so you can mark them. They have [nothing to complete with Anthropic](https://platform.claude.com/docs/en/manage-claude/enterprise-frontier-safeguards/platforms-eligibility-rules#verify-with-anthropic).
* **Not on the list:** Ask your account team. Until Anthropic approves them, treat them as a [customer without EFS](https://platform.claude.com/docs/en/manage-claude/enterprise-frontier-safeguards/platforms-eligibility-rules#customers-without-efs).

The list is confidential under your Agreement with Anthropic: use it only to check eligibility, and share it only with the people who need to see it within your organization to do that work.

## 2. Create and mark the user profile

Create a single user profile for each customer. Mark it as eligible, because being on the list doesn’t give EFS approval. If the customer serves Claude to their own customers, [use two user profiles](https://platform.claude.com/docs/en/manage-claude/enterprise-frontier-safeguards/platforms-eligibility-rules#customers-who-serve-claude) instead.

Your mark covers only that customer, so don’t reuse the user profile for another one. A customer’s user profile shouldn’t change. If you need to change it, don’t change it more than once in any 30-day period.

By marking a customer, you tell Anthropic that you established their eligibility as the EFS terms require, and that you hold the required records. Anthropic might audit those records.

For a customer who [buys API access from you](https://platform.claude.com/docs/en/manage-claude/user-profiles/attribute-requests#decide-who-gets-a-profile), create the user profile with the API, because the Claude Console can’t set `access_type` (java, php: `accessType`; csharp, go: `AccessType`).

<Tabs>
  <Tab title="Claude Console">
    As an Organization Admin, follow **Add user profile** on the [User profiles](https://platform.claude.com/user-profiles) page, or open an existing user profile and turn on **EFS eligible**. If you matched an older list version, select it under **Eligibility list version**, because the newest is preselected.

    If a control doesn’t appear, follow the [fixes for missing controls](https://platform.claude.com/docs/en/manage-claude/enterprise-frontier-safeguards/platforms-troubleshooting#missing-controls).
  </Tab>

  <Tab title="API">
    If the customer has none, [create a user profile](https://platform.claude.com/docs/en/manage-claude/user-profiles/attribute-requests#send-the-create-request). Then, [mark the user profile as eligible](https://platform.claude.com/docs/en/manage-claude/user-profiles/check-eligibility#mark-each-eligible-end-customer) with the same request as for ZDR.

    You can also [create and mark in one request](https://platform.claude.com/docs/en/manage-claude/enterprise-frontier-safeguards/platforms-eligibility-rules#create-and-mark).
  </Tab>
</Tabs>

Store the user profile ID with your customer record.

## 3. Wait for Anthropic’s approval

Anthropic usually decides within seconds and can still decline a customer you marked. The Console shows **Pending** or **Rejected** but nothing for an approval. To see an approval, retrieve the user profile with `GET /v1/user_profiles/{id}` and read `programs.efs` (csharp, go: `Programs.Efs`):

<CodeGroup>
  <CodeGroupItem>
    This sample gets an access token from [CLI sign-in](https://platform.claude.com/docs/en/cli-sdks-libraries/cli/authentication). A workload, such as a server, sends its [federation token](https://platform.claude.com/docs/en/manage-claude/workload-identity-federation#authenticate-from-your-workload) in the `Authorization` header instead.

    ```bash cURL
    curl "https://api.anthropic.com/v1/user_profiles/$PROFILE_ID" \
      -H "Authorization: Bearer $(ant auth print-credentials --access-token)" \
      -H "anthropic-version: 2026-10-21"
    ```
  </CodeGroupItem>

  ```bash CLI
  ant user-profiles retrieve --user-profile-id "$PROFILE_ID"
  ```

  ```python Python
  client = anthropic.Anthropic()

  profile = client.user_profiles.retrieve(profile_id)

  print(profile.programs)
  ```

  ```typescript TypeScript
  const client = new Anthropic();

  const profile = await client.userProfiles.retrieve(profileId);

  console.log(profile.programs);
  ```

  ```csharp C#
  AnthropicClient client = new();

  var profile = await client.UserProfiles.Retrieve(profileId);

  Console.WriteLine(profile.Programs);
  ```

  ```go Go
  client := anthropic.NewClient()

  profile, err := client.UserProfiles.Get(
  	context.Background(),
  	profileID,
  	anthropic.UserProfileGetParams{},
  )
  if err != nil {
  	log.Fatal(err)
  }

  fmt.Println(profile.Programs.RawJSON())
  ```

  ```java Java
  AnthropicClient client = AnthropicOkHttpClient.fromEnv();

  var profile = client.userProfiles().retrieve(profileId);

  IO.println(profile.programs());
  ```

  ```php PHP
  $client = new Client();

  $profile = $client->userProfiles->retrieve($profileId);

  echo json_encode($profile->programs, JSON_PRETTY_PRINT), PHP_EOL;
  ```

  ```ruby Ruby
  client = Anthropic::Client.new

  profile = client.user_profiles.retrieve(profile_id)

  puts profile.programs
  ```

  ```rust Rust
  let client = Client::from_env()?;

  let profile = client.user_profiles().retrieve(&profile_id).await?;

  println!("{:#?}", profile.programs);
  ```
</CodeGroup>

Then, act on `programs.efs.status` (csharp, go: `Programs.Efs.Status`):

| Status | What to do |
| ----- | ----- |
| `pending` | Not decided.<br />Keep their requests out of the workspace with EFS on.<br />Check later. If it stays `pending`, see the [fix for a mark under the ZDR terms](https://platform.claude.com/docs/en/manage-claude/enterprise-frontier-safeguards/platforms-troubleshooting#feature-stays-inactive). |
| `active` | Approved.<br />Continue once the [`storage` and `human_review_exemption` features](https://platform.claude.com/docs/en/manage-claude/enterprise-frontier-safeguards/platforms-status-fields-and-events#programs-field) are `active`. |
| `rejected` | Declined or withdrawn.<br />Treat them as a [customer without EFS](https://platform.claude.com/docs/en/manage-claude/enterprise-frontier-safeguards/platforms-eligibility-rules#customers-without-efs).<br />Marking again doesn’t change this. |

If `programs.efs` (csharp, go: `Programs.Efs`) is `null` (python, rust: `None`; ruby: `nil`; java: `Optional.empty()`) or a feature stays `inactive`, follow the fixes for a [customer with no status](https://platform.claude.com/docs/en/manage-claude/enterprise-frontier-safeguards/platforms-troubleshooting#no-status) or a [feature that stays inactive](https://platform.claude.com/docs/en/manage-claude/enterprise-frontier-safeguards/platforms-troubleshooting#feature-stays-inactive).

If the customer holds their own key and bucket, [set up the customer’s bucket and key](https://platform.claude.com/docs/en/manage-claude/enterprise-frontier-safeguards/platforms-customer-bucket-set-up) next.

## 4. Add the user profile ID to every request

Never send [protected health information](https://platform.claude.com/docs/en/manage-claude/enterprise-frontier-safeguards/platforms-set-up#set-up-key-and-bucket) to a workspace with EFS on. For your first customer, [verify the setup](https://platform.claude.com/docs/en/manage-claude/enterprise-frontier-safeguards/platforms-onboard#test-your-setup) before you send real requests.

[Send the customer’s user profile ID](https://platform.claude.com/docs/en/manage-claude/user-profiles/attribute-requests#attribute-each-request) in the `anthropic-user-profile-id` header, through the [workspace for that request](https://platform.claude.com/docs/en/manage-claude/enterprise-frontier-safeguards/platforms-workspace-rules#choose-the-workspace):

| Request for | Send it through |
| ----- | ----- |
| A customer whose bucket you hold | The workspace with EFS on |
| A customer who holds their own bucket | The customer’s [linked workspace](https://platform.claude.com/docs/en/manage-claude/enterprise-frontier-safeguards/platforms-customer-bucket-set-up#link-a-workspace) |
| A [customer who gets ZDR instead of EFS](https://platform.claude.com/docs/en/manage-claude/enterprise-frontier-safeguards/platforms-eligibility-rules#customers-with-zdr) | The [workspace for ZDR traffic](https://platform.claude.com/docs/en/manage-claude/user-profiles/check-eligibility#separate-eligible-traffic) |
| A [customer with neither EFS nor ZDR](https://platform.claude.com/docs/en/manage-claude/enterprise-frontier-safeguards/platforms-eligibility-rules#customers-without-efs) | The workspace without EFS |
| Your own use | Your [internal organization](https://platform.claude.com/docs/en/manage-claude/enterprise-frontier-safeguards/platforms-internal-organization), with no user profile ID |

For each response with a `msg_...` message ID, log that ID with the user profile ID. The log can help you trace [Safety Cases](https://platform.claude.com/docs/en/manage-claude/enterprise-frontier-safeguards/platforms-manage-customers#your-customers-safety-cases) and [Access Transparency records](https://platform.claude.com/docs/en/manage-claude/enterprise-frontier-safeguards/platforms-manage-customers#access-transparency) to a customer.

## Verify

If you hold the bucket, send test requests with the customer’s user profile ID through the workspace with EFS on. Anthropic attributes them to that customer, so use harmless test content.

The setup works when new objects appear under `slab/` or `safeguards-data/slab/` in your bucket. Wait 10 minutes after the first new object before you send real traffic. If none appear, follow the checks for an [Amazon S3 bucket](https://platform.claude.com/docs/en/manage-claude/enterprise-frontier-safeguards/external-storage?cloud=claude#how-long-changes-take) or a [Cloud Storage bucket](https://platform.claude.com/docs/en/manage-claude/enterprise-frontier-safeguards/external-storage?cloud=claude\&bucket=gcs#confirm-that-objects-arrive).

Two cases use another check:

* **Another workspace already sends data to your bucket:** Follow the EFS setup guide’s [Check your setup](https://platform.claude.com/docs/en/manage-claude/enterprise-frontier-safeguards/setup-console#check-your-setup) section.
* **The customer holds their own bucket:** Use the [check for a linked workspace](https://platform.claude.com/docs/en/manage-claude/enterprise-frontier-safeguards/platforms-customer-bucket-set-up#check-the-result).

## Onboard a customer who applies to Anthropic

For [customers who apply to Anthropic](https://platform.claude.com/docs/en/manage-claude/enterprise-frontier-safeguards/platforms-eligibility-rules#customers-who-apply), these steps replace steps 1–3. When you [set up your organization](https://platform.claude.com/docs/en/manage-claude/enterprise-frontier-safeguards/platforms-set-up), accept the EFS terms, even if you accepted the ZDR terms.

For a [non-promptable offering](https://platform.claude.com/docs/en/manage-claude/user-profiles/promptable-offerings), check [which customers you can serve with EFS](https://platform.claude.com/docs/en/manage-claude/user-profiles/promptable-offerings/requirements#end-customers) before you send any links.

Until the last step, serve the customer as a [customer without EFS](https://platform.claude.com/docs/en/manage-claude/enterprise-frontier-safeguards/platforms-eligibility-rules#customers-without-efs). These steps onboard one customer:

1. If the customer has none, [create a user profile](https://platform.claude.com/docs/en/manage-claude/user-profiles/attribute-requests#send-the-create-request) with `access_type` (java, php: `accessType`; csharp, go: `AccessType`; cli: `--access-type`) set to `application`. If they serve Claude to their own customers, [use two user profiles](https://platform.claude.com/docs/en/manage-claude/enterprise-frontier-safeguards/platforms-eligibility-rules#customers-who-serve-claude).
2. Send the customer [Apply from a vendor’s link](https://platform.claude.com/docs/en/manage-claude/enterprise-frontier-safeguards/apply-from-a-link). Unless they tell you that they already linked the user profile for their internal use, [create an enrollment link](https://platform.claude.com/docs/en/manage-claude/user-profiles-verification-portal#create-the-link) for it when they’re ready.
3. On a schedule, [retrieve the user profile](https://platform.claude.com/docs/en/manage-claude/enterprise-frontier-safeguards/platforms-onboard#check-status) and check its `storage`, `cmek`, and `human_review_exemption` [feature statuses](https://platform.claude.com/docs/en/manage-claude/enterprise-frontier-safeguards/platforms-status-fields-and-events#programs-field). All three become `active` after Anthropic approves the customer and the customer accepts the EFS terms in the Verification Portal. The response might not show a decline, so ask the customer where their application stands.
4. [Set up the customer’s bucket and key](https://platform.claude.com/docs/en/manage-claude/enterprise-frontier-safeguards/platforms-customer-bucket-set-up).
5. Continue at [Add the user profile ID to every request](https://platform.claude.com/docs/en/manage-claude/enterprise-frontier-safeguards/platforms-onboard#name-the-customer).

Keep checking those three features. Use EFS for the customer only while they stay `active`. To end EFS, [move the traffic](https://platform.claude.com/docs/en/manage-claude/enterprise-frontier-safeguards/platforms-offboard#move-off-efs).

## Reference

<CardGroup cols={2}>
  <Card title="Workspace and platform rules" icon="sitemap" href="https://platform.claude.com/docs/en/manage-claude/enterprise-frontier-safeguards/platforms-workspace-rules">
    Credentials, Access Transparency, and other platforms.
  </Card>

  <Card title="Status fields and events" icon="book" href="https://platform.claude.com/docs/en/manage-claude/enterprise-frontier-safeguards/platforms-status-fields-and-events">
    Status values, features, and the change event.
  </Card>
</CardGroup>

## Related topics

<CardGroup cols={3}>
  <Card title="Customer eligibility rules" icon="list" href="https://platform.claude.com/docs/en/manage-claude/enterprise-frontier-safeguards/platforms-eligibility-rules">
    Approved criteria, marks, and customers without EFS.
  </Card>

  <Card title="Manage customers" icon="sliders" href="https://platform.claude.com/docs/en/manage-claude/enterprise-frontier-safeguards/platforms-manage-customers">
    Approvals, Safety Cases, and failures.
  </Card>

  <Card title="Use a customer’s own bucket and key" icon="database" href="https://platform.claude.com/docs/en/manage-claude/enterprise-frontier-safeguards/platforms-customer-bucket">
    When it fits, and what your customer can see.
  </Card>
</CardGroup>