---
title: Set up a customer's own bucket and key
url: https://platform.claude.com/docs/en/manage-claude/enterprise-frontier-safeguards/platforms-customer-bucket-set-up
description: Connect a bucket and key that your customer holds, and link a workspace with Enterprise Frontier Safeguards to that customer.
---

When a customer holds their own bucket with [Enterprise Frontier Safeguards (EFS)](https://platform.claude.com/docs/en/manage-claude/enterprise-frontier-safeguards/platforms), you register their <Where bucket="s3" label="Amazon S3">Amazon S3</Where> <Where bucket="gcs" label="Google Cloud Storage">Google Cloud Storage</Where> bucket, and they create it and any key. Then, you link a workspace to them.

## Prerequisites

You need:

* **Platform:** Claude Platform. For other platforms, start from [EFS availability](https://platform.claude.com/docs/en/manage-claude/enterprise-frontier-safeguards/platforms#availability).
* **Approved user profile:** You [onboarded the customer](https://platform.claude.com/docs/en/manage-claude/enterprise-frontier-safeguards/platforms-onboard), and Anthropic approved their user profile.
* **Access:** You [checked your organization’s access](https://platform.claude.com/docs/en/manage-claude/enterprise-frontier-safeguards/platforms-set-up#anthropic-setup) to EFS and, if you register a customer’s key, to customer-managed keys.
* **Role:** Organization Admin.
* **Bucket details:** From your customer, a new bucket name, its region, and their <Where bucket="s3" label="Amazon S3">AWS account ID</Where> <Where bucket="gcs" label="Google Cloud Storage">Google Cloud project number and project ID</Where>.

<Where bucket="s3" label="Amazon S3">

Before your customer picks a region, send them the [supported AWS regions](https://platform.claude.com/docs/en/manage-claude/enterprise-frontier-safeguards/external-storage?cloud=claude#create-the-bucket) and the check for an [AWS organization policy that blocks Anthropic](https://platform.claude.com/docs/en/manage-claude/enterprise-frontier-safeguards/external-storage?cloud=claude#if-an-aws-organization-policy-blocks-anthropic).

</Where>

<Where bucket="gcs" label="Google Cloud Storage">

Before your customer picks a region, send them the [supported Cloud Storage regions](https://platform.claude.com/docs/en/manage-claude/enterprise-frontier-safeguards/external-storage?cloud=claude\&bucket=gcs#supported-regions) and the [organization policies to check](https://platform.claude.com/docs/en/manage-claude/enterprise-frontier-safeguards/external-storage?cloud=claude\&bucket=gcs#check-your-policies).

</Where>

<Where method="api" label="Admin API">

The calls are those in the [Admin API steps for customer-owned storage](https://platform.claude.com/docs/en/manage-claude/enterprise-frontier-safeguards/external-storage?cloud=claude\&method=api), with the settings on this page. Use a credential from <Where bucket="s3" label="Amazon S3">[Authenticate your requests](https://platform.claude.com/docs/en/manage-claude/enterprise-frontier-safeguards/external-storage?cloud=claude\&method=api#api-authenticate)</Where> <Where bucket="gcs" label="Google Cloud Storage">[Authenticate your Cloud Storage requests](https://platform.claude.com/docs/en/manage-claude/enterprise-frontier-safeguards/external-storage?cloud=claude\&bucket=gcs\&method=api#gcs-api-authenticate)</Where>, not the one for [onboarding calls](https://platform.claude.com/docs/en/manage-claude/enterprise-frontier-safeguards/platforms-workspace-rules#credentials).

</Where>

## 1. Connect the customer’s bucket

<Warning>
  Set the customer’s user profile when you connect the bucket. You can’t add it later, and without it, other customers’ data can end up in the bucket.
</Warning>

Before you connect the bucket, read [what your customer can see](https://platform.claude.com/docs/en/manage-claude/enterprise-frontier-safeguards/platforms-customer-bucket#what-your-customer-can-see). During the beta, talk to your Anthropic account team before you attach a customer’s bucket or register their key. The attach can affect whether Transcripts and Safety Cases arrive in your organization’s buckets, including your own.

<Where method="console" label="Claude Console">

With **Organization** selected at the top of the Claude Console’s [Data retention](https://platform.claude.com/data-controls/retention) page, follow **Connect storage** under **Storage destinations**. For a customer’s bucket, the dialog box needs two more things:

* Select **Use this storage destination exclusively for one of your customers** and their user profile. If the checkbox doesn’t appear, cancel and [register the bucket with the Admin API](https://platform.claude.com/docs/en/manage-claude/enterprise-frontier-safeguards/platforms-customer-bucket-set-up#api-register).
* At <Where bucket="s3" label="Amazon S3">**Create in AWS**</Where> <Where bucket="gcs" label="Google Cloud Storage">**Create in Google Cloud**</Where>, give your customer what the step shows.

</Where>

<Where method="api" label="Admin API">

Call `POST /v1/organizations/external_storage` and set `user_profile_id` (java: `userProfileId`; php: `userProfileID`; csharp, go: `UserProfileID`) to the customer’s user profile ID. <Where bucket="gcs" label="Google Cloud Storage">Send this sample’s request, but replace its `provider_config` (java, php: `providerConfig`; csharp, go: `ProviderConfig`) with the `gcp` one from [Register your bucket](https://platform.claude.com/docs/en/manage-claude/enterprise-frontier-safeguards/external-storage?cloud=claude\&bucket=gcs\&method=api#gcs-api-register).</Where>

<CodeGroup>
  <CodeGroupItem>
    This request sends an access token from `$ANTHROPIC_AUTH_TOKEN`.

    ```bash cURL
    curl https://api.anthropic.com/v1/organizations/external_storage \
      -H "authorization: Bearer $ANTHROPIC_AUTH_TOKEN" \
      -H "anthropic-version: 2026-10-21" \
      -H "anthropic-beta: efs-2026-10-01" \
      -H "content-type: application/json" \
      -d '{
        "display_name": "Example Co retention",
        "user_profile_id": "uprof_011CZkZCu8hGbp5mYRQgUmz9",
        "provider_config": {
          "type": "aws",
          "account_id": "444455556666",
          "bucket_name": "exampleco-claude-retention",
          "region": "us-east-1"
        }
      }'
    ```
  </CodeGroupItem>

  ```bash CLI
  ant beta:organization:external-storage create \
    --display-name "Example Co retention" \
    --user-profile-id uprof_011CZkZCu8hGbp5mYRQgUmz9 \
    --provider-config '{type: aws, account_id: "444455556666", bucket_name: exampleco-claude-retention, region: us-east-1}'
  ```

  ```python Python
  client = anthropic.Anthropic()

  storage = client.beta.organization.external_storage.create(
      display_name="Example Co retention",
      user_profile_id="uprof_011CZkZCu8hGbp5mYRQgUmz9",
      provider_config={
          "type": "aws",
          "account_id": "444455556666",
          "bucket_name": "exampleco-claude-retention",
          "region": "us-east-1",
      },
  )

  print(f"id: {storage.id}")
  print(f"status: {storage.status.type}")
  ```

  ```typescript TypeScript
  const client = new Anthropic();

  const storage = await client.beta.organization.externalStorage.create({
    display_name: "Example Co retention",
    user_profile_id: "uprof_011CZkZCu8hGbp5mYRQgUmz9",
    provider_config: {
      type: "aws",
      account_id: "444455556666",
      bucket_name: "exampleco-claude-retention",
      region: "us-east-1"
    }
  });

  console.log(`id: ${storage.id}`);
  console.log(`status: ${storage.status.type}`);
  ```

  ```csharp C#
  using Anthropic.Models.Beta.Organization.ExternalStorage;

  AnthropicClient client = new();

  var storage = await client.Beta.Organization.ExternalStorage.Create(new()
  {
      DisplayName = "Example Co retention",
      UserProfileID = "uprof_011CZkZCu8hGbp5mYRQgUmz9",
      ProviderConfig = new BetaAwsExternalStorageConfigParam
      {
          AccountID = "444455556666",
          BucketName = "exampleco-claude-retention",
          Region = "us-east-1",
      },
  });

  Console.WriteLine($"id: {storage.ID}");
  Console.WriteLine($"status: {storage.Status.Type.Raw()}");
  ```

  ```go Go
  client := anthropic.NewClient()

  storage, err := client.Beta.Organization.ExternalStorage.New(
  	context.Background(),
  	anthropic.BetaOrganizationExternalStorageNewParams{
  		DisplayName:   anthropic.String("Example Co retention"),
  		UserProfileID: anthropic.String("uprof_011CZkZCu8hGbp5mYRQgUmz9"),
  		ProviderConfig: anthropic.BetaOrganizationExternalStorageNewParamsProviderConfigUnion{
  			OfAWS: &anthropic.BetaAWSExternalStorageConfigParam{
  				AccountID:  "444455556666",
  				BucketName: "exampleco-claude-retention",
  				Region:     "us-east-1",
  			},
  		},
  	},
  )
  if err != nil {
  	log.Fatal(err)
  }

  fmt.Printf("id: %s\n", storage.ID)
  fmt.Printf("status: %s\n", storage.Status.Type)
  ```

  ```java Java
  import com.anthropic.models.beta.organization.externalstorage.BetaAwsExternalStorageConfigParam;
  import com.anthropic.models.beta.organization.externalstorage.ExternalStorageCreateParams;

  void main() {
      AnthropicClient client = AnthropicOkHttpClient.fromEnv();

      var params = ExternalStorageCreateParams.builder()
          .displayName("Example Co retention")
          .userProfileId("uprof_011CZkZCu8hGbp5mYRQgUmz9")
          .providerConfig(BetaAwsExternalStorageConfigParam.builder()
              .accountId("444455556666")
              .bucketName("exampleco-claude-retention")
              .region("us-east-1")
              .build())
          .build();
      var storage = client.beta().organization().externalStorage().create(params);

      IO.println("id: " + storage.id());
      IO.println("status: " + storage.status().type());
  }
  ```

  ```php PHP
  $client = new Client();

  $storage = $client->beta->organization->externalStorage->create(
      displayName: 'Example Co retention',
      userProfileID: 'uprof_011CZkZCu8hGbp5mYRQgUmz9',
      providerConfig: [
          'type' => 'aws',
          'accountID' => '444455556666',
          'bucketName' => 'exampleco-claude-retention',
          'region' => 'us-east-1',
      ],
  );

  echo "id: {$storage->id}\n";
  echo "status: {$storage->status->type}\n";
  ```

  ```ruby Ruby
  client = Anthropic::Client.new

  storage = client.beta.organization.external_storage.create(
    display_name: "Example Co retention",
    user_profile_id: "uprof_011CZkZCu8hGbp5mYRQgUmz9",
    provider_config: {
      type: :aws,
      account_id: "444455556666",
      bucket_name: "exampleco-claude-retention",
      region: "us-east-1"
    }
  )

  puts "id: #{storage.id}"
  puts "status: #{storage.status.type}"
  ```

  ```rust Rust
  // cargo add anthropic --features admin
  use anthropic::{
      Client,
      types::beta::organization::external_storage::{
          BetaAwsExternalStorageConfigParam, ExternalStorageCreateParams,
      },
  };

  #[tokio::main]
  async fn main() -> anthropic::Result<()> {
      let client = Client::from_env()?;

      let provider_config = BetaAwsExternalStorageConfigParam::builder()
          .account_id("444455556666")
          .bucket_name("exampleco-claude-retention")
          .region("us-east-1")
          .build();
      let params = ExternalStorageCreateParams::new(provider_config)
          .display_name("Example Co retention")
          .user_profile_id("uprof_011CZkZCu8hGbp5mYRQgUmz9");
      let external_storage = client.beta().organization().external_storage();
      let storage = external_storage.create(params).await?;

      println!("id: {}", storage.id);
      println!("status: {}", storage.status.kind());
      Ok(())
  }
  ```
</CodeGroup>

Then, <Where bucket="s3" label="Amazon S3">[get the setup file and its commands](https://platform.claude.com/docs/en/manage-claude/enterprise-frontier-safeguards/external-storage?cloud=claude\&method=api#get-the-setup-file)</Where> <Where bucket="gcs" label="Google Cloud Storage">[get the Terraform file and commands](https://platform.claude.com/docs/en/manage-claude/enterprise-frontier-safeguards/external-storage?cloud=claude\&bucket=gcs\&method=api#gcs-api-get-the-setup-file)</Where> from the Claude Console for your customer to run.

</Where>

<Where bucket="gcs" label="Google Cloud Storage">

Give your customer the [Cloud Storage setup steps](https://platform.claude.com/docs/en/manage-claude/enterprise-frontier-safeguards/external-storage?cloud=claude\&bucket=gcs), the Terraform file, and the two `terraform` commands from the Console, which carry their user profile ID. Tell them two things:

* They do only the Google Cloud steps, with the file and commands that you give them. The rest of that page is yours, and they bring failures to you.
* Their folders are under `<organization ID>/<user profile ID>/`, not `<organization ID>/` as other EFS pages show. This covers the access that they grant reviewers, `safeguards-data/slab/`, and `review-responses/`, where Anthropic reads their responses to Safety Cases.

</Where>

<Where method="console" label="Claude Console">

<Where bucket="s3" label="Amazon S3">To review the file first, read the [Amazon S3 setup files](https://platform.claude.com/docs/en/manage-claude/enterprise-frontier-safeguards/platforms-customer-bucket-setup-files#review-only). </Where>After your customer confirms that they ran the setup,<Where bucket="gcs" label="Google Cloud Storage"> wait 10 minutes for the grants to take effect, then</Where> click **Test setup**. If you closed the dialog box, click **Finish setup** beside the bucket first. You can’t select the bucket for a workspace until the test passes.

</Where>

<Where method="api" label="Admin API">

<Where bucket="s3" label="Amazon S3">To review the file first, read the [Amazon S3 setup files](https://platform.claude.com/docs/en/manage-claude/enterprise-frontier-safeguards/platforms-customer-bucket-setup-files#review-only). </Where>After your customer confirms that they ran the setup,<Where bucket="gcs" label="Google Cloud Storage"> wait 10 minutes for the grants to take effect, then</Where> <Where bucket="s3" label="Amazon S3">[activate the bucket](https://platform.claude.com/docs/en/manage-claude/enterprise-frontier-safeguards/external-storage?cloud=claude\&method=api#api-activate)</Where> <Where bucket="gcs" label="Google Cloud Storage">[activate the customer’s bucket](https://platform.claude.com/docs/en/manage-claude/enterprise-frontier-safeguards/external-storage?cloud=claude\&bucket=gcs\&method=api#gcs-api-activate)</Where> as you would your own.

</Where>

## 2. Optional: Send the key setup instructions

The customer’s key is [separate from the bucket’s key](https://platform.claude.com/docs/en/manage-claude/enterprise-frontier-safeguards/customer-managed-keys#if-you-use-your-own-bucket) and protects only data written after [the key takes effect](https://platform.claude.com/docs/en/manage-claude/cmek-how-it-works#when-your-key-takes-effect).

Copy or download `customer-key-setup.md`:

<File filename="customer-key-setup.md" size="sm">
  ````markdown
  # Set up your own encryption key for Claude

  Create a key in your own cloud account, and send its details to the company that
  gave you these instructions. That company registers the key with Anthropic, and
  Anthropic uses it to encrypt certain data at rest. To learn what the key
  protects and what happens if you disable or delete it, see this page:
  https://platform.claude.com/docs/en/manage-claude/cmek

  Use these two IDs, which tie the key to your account with that company:

  - Organization ID: <ORGANIZATION_UUID>
  - User profile ID: <USER_PROFILE_ID>

  Create a new key with the guide for your cloud. Skip the parts headed "In
  Claude" and anything about the Claude Console, because that company handles
  those. Wherever the guide asks for your Anthropic organization ID, use the
  organization ID above, even if your company has its own. If the guide says to
  contact Anthropic, contact that company.

  ## AWS KMS

  1. Follow this guide, with two changes:
     https://platform.claude.com/docs/en/manage-claude/cmek-aws-kms
     - Don't limit the key to specific workspaces.
     - In the key policy, replace the `StringEquals` block with this one:

       ```json
       "StringEquals": {
         "kms:EncryptionContext:anthropic:org_uuid": ["<ORGANIZATION_UUID>"],
         "kms:EncryptionContext:anthropic:user_profile_id": ["<USER_PROFILE_ID>"]
       }
       ```

  2. Send back the key's ARN.

  ## Google Cloud KMS

  1. Follow this guide:
     https://platform.claude.com/docs/en/manage-claude/cmek-google-cloud-kms
     Where the guide adds the organization label, also add the label
     `anthropic-efs-user-profile`, set to the user profile ID in lowercase.
  2. Send back the key's full resource name.

  ## Azure Key Vault

  1. Follow this guide:
     https://platform.claude.com/docs/en/manage-claude/cmek-azure-key-vault
     Where the guide adds the organization tag, also add the tag
     `anthropic-efs-user-profile`, set to the user profile ID with its capitals
     kept.
  2. Send back the vault URI, key name, and tenant ID.
  ````
</File>

Edit it in three places before you send it to your customer:

* Replace every `<ORGANIZATION_UUID>` with the ID of the organization that carries your customers’ traffic, not your [internal organization](https://platform.claude.com/docs/en/manage-claude/enterprise-frontier-safeguards/platforms-internal-organization). It’s the UUID on the [organization settings](https://platform.claude.com/settings/organization) page, without the `org_` prefix.
* Replace every `<USER_PROFILE_ID>` with the customer’s user profile ID.
* Add where to send the details.

## 3. Optional: Check and add the customer’s key

<Where method="api" label="Admin API">

<Warning>
  Accept only letters, digits, `:`, `/`, `.`, `-`, and `_` in the key values that a customer sends back. The `ant` CLI treats a value such as `@.env` as a file name and sends that file’s contents.
</Warning>

</Where>

Anthropic doesn’t check who owns a key, and whoever owns it controls the encryption of your customer’s data. First, confirm that the AWS account, Google Cloud project, or Azure tenant in the values your customer sends back is theirs. Use your own records or a contact you already trust.

<Where method="console" label="Claude Console">

Follow **Add key** under **Encryption keys** on the [Data retention](https://platform.claude.com/data-controls/retention) page, and select **Use this key exclusively for one of your customers**. If that checkbox doesn’t appear, close the dialog box and [add the key with the Admin API](https://platform.claude.com/docs/en/manage-claude/enterprise-frontier-safeguards/platforms-customer-bucket-set-up#api-key).

</Where>

<Where method="api" label="Admin API">

[Create and validate the external key](https://platform.claude.com/docs/en/manage-claude/cmek-admin-api#create-validate-attach), and also set `user_profile_id` (java: `userProfileId`; php: `userProfileID`; csharp, go: `UserProfileID`). Stop before the attach step.

</Where>

## 4. Create the linked workspace

Before you create the workspace, read [what EFS changes and the rule against protected health information](https://platform.claude.com/docs/en/manage-claude/enterprise-frontier-safeguards/platforms-set-up#set-up-key-and-bucket). One change is that [Access Transparency](https://platform.claude.com/docs/en/manage-claude/enterprise-frontier-safeguards/platforms-workspace-rules#when-it-turns-on) turns on permanently for the workspace. Keep three more things in mind:

* You can’t change or remove the workspace’s customer. Never reuse the workspace and its user profile for another customer, or the new customer’s safety data goes to the first customer’s bucket and key.
* The bucket <Where bucket="s3" label="Amazon S3">[is tied to your Anthropic organization](https://platform.claude.com/docs/en/manage-claude/enterprise-frontier-safeguards/external-storage?cloud=claude#before-you-begin)</Where> <Where bucket="gcs" label="Google Cloud Storage">[is tied to your organization](https://platform.claude.com/docs/en/manage-claude/enterprise-frontier-safeguards/external-storage?cloud=claude\&bucket=gcs#gcs-use-your-bucket-in-a-workspace)</Where> from its first successful attach.
* Attaching a key is permanent. You can’t delete Anthropic’s record of the key, even after you archive the workspace and delete the user profile.

If the customer already has a linked workspace, follow [Workspaces already linked to a customer](https://platform.claude.com/docs/en/manage-claude/enterprise-frontier-safeguards/platforms-customer-bucket-setup-files#existing-linked-workspace). Otherwise, create a new workspace and move any existing traffic to it.

### Create the workspace

<Where method="console" label="Claude Console">

Follow **Create workspace** on the [Workspaces](https://platform.claude.com/settings/workspaces) page. Select **Use this workspace exclusively for one of your customers**, **Enterprise Frontier Safeguards**, their bucket for [both storage settings](https://platform.claude.com/docs/en/manage-claude/enterprise-frontier-safeguards/customer-owned-storage#the-two-storage-settings), and any key.

</Where>

<Where method="api" label="Admin API">

<Where bucket="s3" label="Amazon S3">[Create the workspace](https://platform.claude.com/docs/en/manage-claude/enterprise-frontier-safeguards/external-storage?cloud=claude\&method=api#api-create-workspace-attached)</Where> <Where bucket="gcs" label="Google Cloud Storage">[Create the workspace](https://platform.claude.com/docs/en/manage-claude/enterprise-frontier-safeguards/external-storage?cloud=claude\&bucket=gcs\&method=api#gcs-api-create-workspace-attached)</Where> with a credential that can attach storage, and set these fields:

| Field | Value |
| ----- | ----- |
| `user_profile_id` (java: `userProfileId`; php: `userProfileID`; csharp, go: `UserProfileID`) | The customer’s user profile ID, which [links the workspace](https://platform.claude.com/docs/en/manage-claude/user-profiles/attribute-requests#if-a-workspace-has-a-profile-attached) |
| `safeguards_storage` (java, php: `safeguardsStorage`; csharp, go: `SafeguardsStorage`)<br />`transcripts_storage` (java, php: `transcriptsStorage`; csharp, go: `TranscriptsStorage`) | The bucket that you registered, in both |
| `external_key_id` (java: `externalKeyId`; php: `externalKeyID`; csharp, go: `ExternalKeyID`) | The key, if you registered one |

If the request returns `baa_confirmation_required`, [create the workspace in the Claude Console](https://platform.claude.com/docs/en/manage-claude/enterprise-frontier-safeguards/platforms-customer-bucket-set-up#console-workspace) instead.

</Where>

## 5. Tell your customer what to expect

Tell your customer four things:

* Anthropic doesn’t notify them of a Safety Case, and you can’t respond for them. They set up [alerts for new files](https://platform.claude.com/docs/en/manage-claude/enterprise-frontier-safeguards/safety-case-files#alerts) and answer with a [response file](https://platform.claude.com/docs/en/manage-claude/enterprise-frontier-safeguards/safety-case-files#response-file)<Where bucket="gcs" label="Google Cloud Storage">, in the [customer’s own folders](https://platform.claude.com/docs/en/manage-claude/enterprise-frontier-safeguards/platforms-customer-bucket-set-up#gcs-folders)</Where>.
* New objects <Where bucket="s3" label="Amazon S3">[can take a while to appear](https://platform.claude.com/docs/en/manage-claude/enterprise-frontier-safeguards/external-storage?cloud=claude#how-long-changes-take)</Where> <Where bucket="gcs" label="Google Cloud Storage">[can take time to appear](https://platform.claude.com/docs/en/manage-claude/enterprise-frontier-safeguards/external-storage?cloud=claude\&bucket=gcs#confirm-that-objects-arrive)</Where> in their bucket.
* If they need more time on a Safety Case, they tell you before its 7-day response period ends, as in [Reach out for help](https://platform.claude.com/docs/en/manage-claude/enterprise-frontier-safeguards/flagged-cases#get-help).
* On Claude Platform, their Transcripts leave out your system prompt, tool definitions, MCP server definitions, and output schemas.

## Verify

Before you send real traffic, send test requests with the customer’s user profile ID through the linked workspace to <Where bucket="s3" label="Amazon S3">[confirm that the attach took effect](https://platform.claude.com/docs/en/manage-claude/enterprise-frontier-safeguards/external-storage?cloud=claude#how-long-changes-take)</Where> <Where bucket="gcs" label="Google Cloud Storage">[confirm that objects arrive](https://platform.claude.com/docs/en/manage-claude/enterprise-frontier-safeguards/external-storage?cloud=claude\&bucket=gcs#confirm-that-objects-arrive)</Where>. Your customer checks their bucket for the new objects<Where bucket="gcs" label="Google Cloud Storage">, in the [customer’s own folders](https://platform.claude.com/docs/en/manage-claude/enterprise-frontier-safeguards/platforms-customer-bucket-set-up#gcs-folders)</Where>.

Then, send their requests through the linked workspace, with the [user profile ID on every request](https://platform.claude.com/docs/en/manage-claude/enterprise-frontier-safeguards/platforms-onboard#name-the-customer). An unlinked workspace also accepts their requests but applies its own key, bucket, and retention settings to their data.

## Reference

<CardGroup cols={2}>
  <Card title="Bucket lookup and setup files" icon="file" href="https://platform.claude.com/docs/en/manage-claude/enterprise-frontier-safeguards/platforms-customer-bucket-setup-files">
    Find buckets, reuse a linked workspace, and review the files.
  </Card>

  <Card title="Workspace and platform rules" icon="sitemap" href="https://platform.claude.com/docs/en/manage-claude/enterprise-frontier-safeguards/platforms-workspace-rules">
    Credentials, Access Transparency, and other platforms.
  </Card>
</CardGroup>

## Related topics

<CardGroup cols={2}>
  <Card title="Use a customer’s own bucket and key" icon="database" href="https://platform.claude.com/docs/en/manage-claude/enterprise-frontier-safeguards/platforms-customer-bucket">
    When it fits, and what your customer can see.
  </Card>

  <Card title="Manage customers" icon="sliders" href="https://platform.claude.com/docs/en/manage-claude/enterprise-frontier-safeguards/platforms-manage-customers">
    Approvals, Safety Cases, and failures.
  </Card>
</CardGroup>