---
title: Set up your organization to offer Enterprise Frontier Safeguards
url: https://platform.claude.com/docs/en/manage-claude/enterprise-frontier-safeguards/platforms-set-up
description: Accept the terms, connect your bucket, and create the workspaces that carry your customers' traffic. You do this once.
---

These steps prepare your organization to [offer Enterprise Frontier Safeguards (EFS) to your customers](https://platform.claude.com/docs/en/manage-claude/enterprise-frontier-safeguards/platforms) on Claude Platform. Some settings can’t be undone, so the order matters.

On Amazon Bedrock, follow [Offer Enterprise Frontier Safeguards on Amazon Bedrock](https://platform.claude.com/docs/en/manage-claude/enterprise-frontier-safeguards/platforms-amazon-bedrock) instead. For other platforms, start from [EFS availability](https://platform.claude.com/docs/en/manage-claude/enterprise-frontier-safeguards/platforms#availability).

## Prerequisites

As an Organization Admin, do every step in the organization that carries your customers’ traffic. You need:

* **Approval:** Anthropic approved your company to [offer EFS](https://platform.claude.com/docs/en/manage-claude/enterprise-frontier-safeguards/platforms#become-a-platform-provider). Not every approved company can offer it for a [promptable offering](https://platform.claude.com/docs/en/manage-claude/enterprise-frontier-safeguards/platforms#who-must-be-eligible).
* **Your path:** You [chose a path](https://platform.claude.com/docs/en/manage-claude/enterprise-frontier-safeguards/platforms#choose-your-path), because steps 3 and 4 depend on who holds the key and bucket.

<Where method="api" label="Admin API">

Steps 3 and 4 follow the [Admin API steps for customer-owned storage](https://platform.claude.com/docs/en/manage-claude/enterprise-frontier-safeguards/external-storage?cloud=claude\&method=api). Use a credential from [Authenticate your requests](https://platform.claude.com/docs/en/manage-claude/enterprise-frontier-safeguards/external-storage?cloud=claude\&method=api#api-authenticate), not the one for [onboarding calls](https://platform.claude.com/docs/en/manage-claude/enterprise-frontier-safeguards/platforms-workspace-rules#credentials).

</Where>

## 1. Accept the EFS terms

Before you accept, read [what getting access to EFS changes](https://platform.claude.com/docs/en/manage-claude/enterprise-frontier-safeguards/setup-console#what-getting-access-changes) and [what can block EFS for your internal organization](https://platform.claude.com/docs/en/manage-claude/enterprise-frontier-safeguards/platforms-internal-organization#what-can-block-efs-for-the-internal-organization). If your customers’ traffic includes protected health information (PHI), first plan to [split traffic with PHI](https://platform.claude.com/docs/en/manage-claude/enterprise-frontier-safeguards/platforms-workspace-rules#traffic-with-phi).

If your company has both a Business Associate Agreement (BAA) with Anthropic and Legacy Zero Data Retention (ZDR), [use EFS in a new organization](https://platform.claude.com/docs/en/manage-claude/enterprise-frontier-safeguards/setup-console#baa). Don’t confirm that your current organization is free of PHI, either in the Verification Portal or through your account team.

Keep your customers’ traffic in one organization and your own internal use of Claude in another. Separate workspaces in one organization aren’t enough.

In the [Verification Portal](https://portal.anthropic.com), these choices are hard or impossible to reverse:

* **Customer use:** The **Enterprise Frontier Safeguards** card under **Programs** should mention your customers. If it doesn’t, choose **Customer use** when the portal asks, before you accept. You can’t [switch back from Customer use](https://platform.claude.com/docs/en/manage-claude/enterprise-frontier-safeguards/setup-console#accept-the-terms-steps) yourself. If that choice isn’t offered, stop and [ask your account team](https://platform.claude.com/docs/en/manage-claude/enterprise-frontier-safeguards/platforms#become-a-platform-provider).
* **Internal organization:** The card’s setup steps can [create or link your internal organization](https://platform.claude.com/docs/en/manage-claude/enterprise-frontier-safeguards/platforms-internal-organization#create-or-link-the-internal-organization), and that link can’t be undone.
* **PHI:** Confirming that an organization doesn’t process protected health information (PHI) [rules out HIPAA readiness](https://platform.claude.com/docs/en/manage-claude/enterprise-frontier-safeguards/setup-console#phi) for it. An organization that processes PHI doesn’t get EFS. If the portal creates or links another organization for customer use, do the remaining steps in that one. If yours processes PHI and the portal offers no other, stop and ask your account team.

If you haven’t yet, accept the current terms on the portal’s **Enterprise Frontier Safeguards** card. They cover your own use of EFS and your customers’ use. Any other terms card is for separate terms. Follow the EFS card’s setup steps until they send you to the Claude Console.

## 2. Check your access

In the Claude Console, select the organization that carries your customers’ traffic. On the [Programs](https://platform.claude.com/settings/programs) page, look for a **Configure** button on **Enterprise Frontier Safeguards**. The button means that the organization has access to EFS. If it’s missing, reload the page after a few minutes.

[Customer-managed keys](https://platform.claude.com/docs/en/manage-claude/enterprise-frontier-safeguards/customer-managed-keys) are optional, and access to them can take a day longer. To use your key or a customer’s, select **Organization** on the [Data retention](https://platform.claude.com/data-controls/retention) page. Wait for **Encryption keys** to appear there before you register the key or create the workspace.

Before you continue, check these cases:

| Case | What to do |
| ----- | ----- |
| **Configure** is still missing. | Check the [cases that need another step](https://platform.claude.com/docs/en/manage-claude/enterprise-frontier-safeguards/setup-console#accept-the-terms-steps). |
| The organization has or once had EFS only for your own use. | Have your Anthropic account team confirm that you can offer EFS to your customers.<br />Without an account team, contact the [Anthropic sales team](https://claude.com/contact-sales). |
| You want to use a key, and **Encryption keys** is still missing after a day. | Ask your account team or [contact support](https://support.claude.com/en/articles/9015913-how-to-get-support). |

## 3. Connect your bucket

Skip steps 3 and 4 if all your customers [hold their own key and bucket](https://platform.claude.com/docs/en/manage-claude/enterprise-frontier-safeguards/platforms-customer-bucket).

Use a bucket that can receive [Transcripts and Safety Cases](https://platform.claude.com/docs/en/manage-claude/enterprise-frontier-safeguards/external-storage?cloud=claude#case-and-transcript-bucket). Transcripts are readable copies of prompts and responses. Without such a bucket, you get no Safety Cases for requests that carry a user profile ID.

<Where method="console" label="Claude Console">

With **Organization** selected at the top of the Console’s [Data retention](https://platform.claude.com/data-controls/retention) page, follow **Connect storage** under **Storage destinations** with your cloud team. [Set up customer-owned storage](https://platform.claude.com/docs/en/manage-claude/enterprise-frontier-safeguards/external-storage?cloud=claude) covers the part in your cloud account. [Create and register your customer-managed key](https://platform.claude.com/docs/en/manage-claude/enterprise-frontier-safeguards/customer-managed-keys) if you use one.

</Where>

<Where method="api" label="Admin API">

[Set up customer-owned storage](https://platform.claude.com/docs/en/manage-claude/enterprise-frontier-safeguards/external-storage?cloud=claude) covers the part in your cloud account. In the Admin API steps, use these settings:

* **[Register the bucket](https://platform.claude.com/docs/en/manage-claude/enterprise-frontier-safeguards/external-storage?cloud=claude\&method=api#api-register):** Send no user profile ID.
* **[Create and validate your key](https://platform.claude.com/docs/en/manage-claude/cmek-admin-api#create-validate-attach):** If you use one, stop before the attach step.

</Where>

## 4. Create the workspace that has EFS on

Turning on EFS for a new or existing workspace turns off Anthropic Human Review, an Anthropic team’s review of what safety monitoring finds. It also has these effects:

| Area | Effect |
| ----- | ----- |
| Batches | The workspace refuses new batches [if your organization has Legacy ZDR](https://platform.claude.com/docs/en/manage-claude/enterprise-frontier-safeguards/human-review-and-access-transparency#turn-off-anthropic-human-review).<br />Otherwise, Anthropic [stores their prompts and responses outside your bucket](https://platform.claude.com/docs/en/manage-claude/enterprise-frontier-safeguards/faq#data-and-retention). |
| Agents | The workspace [refuses some features](https://platform.claude.com/docs/en/manage-claude/enterprise-frontier-safeguards/human-review-and-access-transparency#turn-off-anthropic-human-review), such as new Claude Managed Agents sessions. Existing sessions stop accepting new messages. |
| Access Transparency | [Access Transparency turns on](https://platform.claude.com/docs/en/manage-claude/enterprise-frontier-safeguards/platforms-workspace-rules#when-it-turns-on) permanently for the workspace.<br />It records when Anthropic personnel access [covered data](https://platform.claude.com/docs/en/manage-claude/access-transparency#what-access-transparency-covers). It might record nothing for up to 2 hours after it turns on. |
| Claude Code data sharing | Turning off Human Review ends Claude Code data sharing in the [Development Partner Program](https://code.claude.com/docs/en/data-usage#development-partner-program) for your whole organization. |
| Bucket and key | After you attach your bucket, no other Anthropic organization can use it for customer-owned storage.<br />Attaching a customer-managed key is permanent. |

### Create the workspace

<Warning>
  EFS is not a [HIPAA-eligible service](https://platform.claude.com/docs/en/manage-claude/api-and-data-retention#hipaa-readiness) and is not covered under your Business Associate Agreement (BAA). Do not send protected health information (PHI) to a workspace that uses EFS.
</Warning>

This rule includes PHI that you send on behalf of your customers. [Plan your setup](https://platform.claude.com/docs/en/manage-claude/enterprise-frontier-safeguards/setup-console#plan-your-setup) says where to run workloads with PHI.

To use a workspace that already exists, follow [Existing workspaces and Legacy ZDR](https://platform.claude.com/docs/en/manage-claude/enterprise-frontier-safeguards/platforms-workspace-rules#existing-workspaces) instead. If it carries traffic, some requests can stay uncovered by Access Transparency for as long as they’re kept.

<Where method="console" label="Claude Console">

Follow **Create workspace** on the [Workspaces](https://platform.claude.com/settings/workspaces) page. Select **Enterprise Frontier Safeguards**, your bucket for [both storage settings](https://platform.claude.com/docs/en/manage-claude/enterprise-frontier-safeguards/customer-owned-storage#the-two-storage-settings), and your key if you use one.

If the page asks a question about your end users, answer it with the test in [Promptable and non-promptable offerings](https://platform.claude.com/docs/en/manage-claude/user-profiles/promptable-offerings#classify-an-offering). If you answer **No**, pick a [user profile for your whole application](https://platform.claude.com/docs/en/manage-claude/enterprise-frontier-safeguards/platforms-whole-application) or let setup create one, which sends Anthropic your answer.

</Where>

<Where method="api" label="Admin API">

The Claude Console can request approval of a [user profile for your whole application](https://platform.claude.com/docs/en/manage-claude/enterprise-frontier-safeguards/platforms-whole-application). If you need that approval, [create the workspace in the Console](https://platform.claude.com/docs/en/manage-claude/enterprise-frontier-safeguards/platforms-set-up#console-workspace).

Otherwise, [create the workspace with the Admin API](https://platform.claude.com/docs/en/manage-claude/enterprise-frontier-safeguards/external-storage?cloud=claude\&method=api#api-create-workspace-attached) and set both `safeguards_storage` (java, php: `safeguardsStorage`; csharp, go: `SafeguardsStorage`) and `transcripts_storage` (java, php: `transcriptsStorage`; csharp, go: `TranscriptsStorage`) to your bucket. If you use a key, also set `external_key_id` (java: `externalKeyId`; php: `externalKeyID`; csharp, go: `ExternalKeyID`). If the request returns `baa_confirmation_required`, [create the workspace in the Claude Console](https://platform.claude.com/docs/en/manage-claude/enterprise-frontier-safeguards/platforms-set-up#console-workspace) instead.

If the two storage fields name different buckets, Transcripts and Safety Cases might not arrive, so [use the same bucket](https://platform.claude.com/docs/en/manage-claude/enterprise-frontier-safeguards/external-storage?cloud=claude\&method=api#api-attach-transcripts).

</Where>

## 5. Optional: Create a workspace for customers without EFS

Before you serve a customer who [isn’t eligible for EFS](https://platform.claude.com/docs/en/manage-claude/enterprise-frontier-safeguards/platforms#confirm-eligibility), create a separate workspace with EFS off and [Human Review](https://platform.claude.com/docs/en/manage-claude/enterprise-frontier-safeguards/human-review-and-access-transparency) on. There, models that [require 30-day data retention](https://platform.claude.com/docs/en/manage-claude/api-and-data-retention#model-specific-data-retention-requirements) need the **Anthropic managed** card, the Console’s option for storage that Anthropic runs.

## Verify

In the workspace’s side panel on the [Workspaces](https://platform.claude.com/settings/workspaces) page, check that **Case review by** reads **My organization** or **My organization (approved user profiles only)**.

Before you send real traffic, [confirm that the bucket change took effect](https://platform.claude.com/docs/en/manage-claude/enterprise-frontier-safeguards/external-storage?cloud=claude#how-long-changes-take). Until then, Sealed Safety Data might go to Anthropic-managed storage.

Send [test requests](https://platform.claude.com/docs/en/manage-claude/enterprise-frontier-safeguards/platforms-onboard#test-your-setup) only after Anthropic approves your first user profile. To get that approval, [onboard your first customer](https://platform.claude.com/docs/en/manage-claude/enterprise-frontier-safeguards/platforms-onboard) or [use one user profile for your whole application](https://platform.claude.com/docs/en/manage-claude/enterprise-frontier-safeguards/platforms-whole-application).

## More on EFS for your customers

<CardGroup cols={2}>
  <Card title="Offer EFS to your customers" icon="shield" href="https://platform.claude.com/docs/en/manage-claude/enterprise-frontier-safeguards/platforms">
    How it works, and which path fits.
  </Card>

  <Card title="Troubleshooting" icon="wrench" href="https://platform.claude.com/docs/en/manage-claude/enterprise-frontier-safeguards/platforms-troubleshooting">
    Refused changes, missing controls, and error codes.
  </Card>
</CardGroup>

## Reference

<CardGroup cols={2}>
  <Card title="Workspace and platform rules" icon="sitemap" href="https://platform.claude.com/docs/en/manage-claude/enterprise-frontier-safeguards/platforms-workspace-rules">
    Credentials, Access Transparency, and other platforms.
  </Card>

  <Card title="Status fields and events" icon="book" href="https://platform.claude.com/docs/en/manage-claude/enterprise-frontier-safeguards/platforms-status-fields-and-events">
    Status values, features, and the change event.
  </Card>
</CardGroup>