---
title: Troubleshoot Enterprise Frontier Safeguards for your customers
url: https://platform.claude.com/docs/en/manage-claude/enterprise-frontier-safeguards/platforms-troubleshooting
description: Fix refused changes, missing controls, unapproved user profiles, and errors with a customer's bucket or key.
---

These fixes apply when you [offer Enterprise Frontier Safeguards (EFS) to your customers](https://platform.claude.com/docs/en/manage-claude/enterprise-frontier-safeguards/platforms). First, make sure that you use the latest version of the [client SDK](https://platform.claude.com/docs/en/cli-sdks-libraries/overview) or the [`ant` CLI](https://platform.claude.com/docs/en/cli-sdks-libraries/cli/quickstart). The eligibility list and marking samples need it.

## Anthropic refuses a change to a workspace

| What Anthropic refused | Fix |
| ----- | ----- |
| Turning on EFS or turning off [Anthropic Human Review](https://platform.claude.com/docs/en/manage-claude/enterprise-frontier-safeguards/human-review-and-access-transparency#turn-off-anthropic-human-review) while the Compliance API is off | [Turn on the Compliance API](https://platform.claude.com/docs/en/manage-claude/compliance-api-access#set-up-the-compliance-api). |
| Turning on EFS or turning off Human Review on the Default Workspace | Use a workspace other than the Default Workspace. |
| Attaching a bucket or key while Human Review is still on | With the Admin API, attach the bucket and turn off Human Review in one request that [sets both storage fields](https://platform.claude.com/docs/en/manage-claude/enterprise-frontier-safeguards/external-storage?cloud=claude\&method=api#api-attach-transcripts). |

## You can’t download the eligibility list or mark a customer

If your customers [apply to Anthropic directly](https://platform.claude.com/docs/en/manage-claude/enterprise-frontier-safeguards/platforms-eligibility-rules#customers-who-apply), you don’t get the list or mark customers. The 404 error on the newest list version and the 403 error on a mark are expected and need no fix.

| What you see | Fix |
| ----- | ----- |
| A 404 error on the request for the newest list version, or an empty `data` list | Check that the credential isn’t from your [internal organization](https://platform.claude.com/docs/en/manage-claude/enterprise-frontier-safeguards/platforms-internal-organization) and that your organization is approved to offer EFS and has [accepted the EFS terms](https://platform.claude.com/docs/en/manage-claude/enterprise-frontier-safeguards/platforms-set-up#sign-the-terms). The download needs both.<br />If the error remains or the list is empty, ask your Anthropic account team. |
| A 403 error on a request that marks a customer | Ask your account team. |
| You can’t use the API | Ask your account team for the list and each new version.<br />They send each as a CSV file with that version’s ID. |
| A 400, 429, or 503 error on either request, or a 404 error when you download the list’s file | Follow [Download the list with the API](https://platform.claude.com/docs/en/manage-claude/user-profiles/check-eligibility#download-with-the-api) or [Mark each eligible end customer](https://platform.claude.com/docs/en/manage-claude/user-profiles/check-eligibility#mark-each-eligible-end-customer). |

## A control is missing in the Claude Console

| Missing control | Fix |
| ----- | ----- |
| **Add user profile** | [Create the user profile with the API](https://platform.claude.com/docs/en/manage-claude/user-profiles/attribute-requests#create-a-profile-for-each-end-customer). |
| **Configure** on the **Programs** page | [Check your access to EFS](https://platform.claude.com/docs/en/manage-claude/enterprise-frontier-safeguards/platforms-set-up#anthropic-setup). |
| **EFS eligible** | Check that you have the Organization Admin role and that your organization [accepted the EFS terms](https://platform.claude.com/docs/en/manage-claude/enterprise-frontier-safeguards/platforms-set-up#sign-the-terms).<br />If both are true, ask your account team. |
| **Encryption keys** | Check that you have the Organization Admin role and that **Organization** is selected on the **Data retention** page.<br />If the control is still missing a day after you got [access to EFS](https://platform.claude.com/docs/en/manage-claude/enterprise-frontier-safeguards/platforms-set-up#anthropic-setup), ask your account team or [contact support](https://support.claude.com/en/articles/9015913-how-to-get-support). |
| **Eligibility list version** | The Console can’t record a list match.<br />For a customer you found on the list, [mark the customer with the API](https://platform.claude.com/docs/en/manage-claude/enterprise-frontier-safeguards/platforms-onboard#mark-eligible). |
| The version you matched against, under **Eligibility list version** | First, match the customer against the [newest eligibility list](https://platform.claude.com/docs/en/manage-claude/enterprise-frontier-safeguards/platforms-manage-customers#check-for-new-versions). |
| A download for the eligibility list | The Console has none.<br />[Download the list with the API](https://platform.claude.com/docs/en/manage-claude/user-profiles/check-eligibility#download-with-the-api). |
| **Use this workspace exclusively for one of your customers** | Create the customer’s user profile first, because the checkbox needs at least one.<br />If it’s still missing, ask your account team. |

## A customer has no status

The customer’s [EFS status](https://platform.claude.com/docs/en/manage-claude/enterprise-frontier-safeguards/platforms-status-fields-and-events#programs-field), `programs.efs` (csharp, go: `Programs.Efs`), is `null` (python, rust: `None`; ruby: `nil`; java: `Optional.empty()`) if your organization isn’t set up for programs or the customer isn’t marked as eligible. A `null` (python, rust: `None`; ruby: `nil`; java: `Optional.empty()`) value doesn’t say whether Anthropic declined the user profile. For a marked user profile, a decline normally reads `rejected`.

A customer who [applies to Anthropic directly](https://platform.claude.com/docs/en/manage-claude/enterprise-frontier-safeguards/platforms-eligibility-rules#customers-who-apply) has no mark, so only the first of the following steps applies. Until Anthropic approves them, their status can be empty. If the status is still empty after that step, ask the customer where their application stands.

If you expected a status, these steps find the cause:

<Steps>
  <Step title="Read the status again">
    Retrieve the individual user profile without any beta whose name starts with `user-profiles-`, because some of those betas leave out `programs` (csharp, go: `Programs`).
  </Step>

  <Step title="Look for the mark">
    Retrieve it again with the `platform-efs-attestation-2026-11-05` beta and read `policy_attestations` (java, php: `policyAttestations`; csharp, go: `PolicyAttestations`). Without that beta, `policy_attestations` (java, php: `policyAttestations`; csharp, go: `PolicyAttestations`) might be empty, so the response can’t confirm a mark. A mark made in the Console might have the type `unspecified`, and it still counts.
  </Step>

  <Step title="Mark the customer if needed">
    If the customer has no mark and you found them eligible, follow [Create and mark the user profile](https://platform.claude.com/docs/en/manage-claude/enterprise-frontier-safeguards/platforms-onboard#mark-eligible). Don’t mark a [user profile for your whole application](https://platform.claude.com/docs/en/manage-claude/enterprise-frontier-safeguards/platforms-whole-application).
  </Step>

  <Step title="Ask your account team">
    If `programs.efs` (csharp, go: `Programs.Efs`) is still `null` (python, rust: `None`; ruby: `nil`; java: `Optional.empty()`) for a marked customer, ask your account team.
  </Step>
</Steps>

## A customer’s feature stays `inactive`

A [feature that a customer’s approval covers](https://platform.claude.com/docs/en/manage-claude/enterprise-frontier-safeguards/platforms-status-fields-and-events#programs-field), such as `storage`, can stay `inactive`. Check whether you marked the customer while you had only the zero data retention (ZDR) terms. That mark leaves `storage` set to `inactive`, and the status can stay `pending`.

To move that customer to EFS, follow these steps:

1. Finish [setting up your organization](https://platform.claude.com/docs/en/manage-claude/enterprise-frontier-safeguards/platforms-set-up), including the EFS terms.
2. Have your account team confirm that you can mark this customer for EFS. Wait for the answer, because the next steps end the customer’s ZDR.
3. Move the customer’s ZDR requests to [30-day retention](https://platform.claude.com/docs/en/manage-claude/user-profiles/check-eligibility#separate-eligible-traffic) or pause them.
4. [Remove the mark](https://platform.claude.com/docs/en/manage-claude/user-profiles/check-eligibility#remove-a-mark).
5. [Mark the customer again](https://platform.claude.com/docs/en/manage-claude/enterprise-frontier-safeguards/platforms-onboard#mark-eligible).
6. [Check their status](https://platform.claude.com/docs/en/manage-claude/enterprise-frontier-safeguards/platforms-onboard#check-status). Wait for Anthropic to approve the user profile before you move their requests to a workspace with EFS on.

For any other cause, ask your account team. If you don’t have one, contact the [Anthropic sales team](https://claude.com/contact-sales).

## A bucket’s activation is refused after you deleted the customer’s user profile

Delete the bucket’s registration, then [register the customer’s bucket again](https://platform.claude.com/docs/en/manage-claude/enterprise-frontier-safeguards/platforms-customer-bucket-set-up#connect-the-bucket) with their current user profile and a new bucket name. Give your customer the new file and commands from **Finish setup**.

## You can’t respond to a Safety Case or read a message

| What you see | Fix |
| ----- | ----- |
| A 403 error when you respond to a [Safety Case](https://platform.claude.com/docs/en/manage-claude/enterprise-frontier-safeguards/flagged-cases) | If your customer reviews that Safety Case from their own bucket, leave the response to them. |
| A 404 error when you [read a message](https://platform.claude.com/docs/en/manage-claude/enterprise-frontier-safeguards/safety-cases-api#read-a-message) | If you hold the bucket, look for the [message’s Transcript](https://platform.claude.com/docs/en/manage-claude/enterprise-frontier-safeguards/safety-case-files#transcript) there.<br />If your customer holds it, they review it. |

Retrying doesn’t fix the 404 error in two cases:

* An access token can’t read a message in the organization that carries your customers’ traffic.
* No key or access token can read a message from a workspace that is or was linked to a user profile.

## Registering a webhook endpoint returns a 403 or 404 error

Check the [organization webhook errors](https://platform.claude.com/docs/en/manage-claude/organization-webhooks#errors). If that section doesn’t explain the error, ask your Anthropic account team.

## Errors

### `storage_not_approved` and other approval errors

In a workspace with EFS on, Anthropic can refuse a request with a 400 error. Its `error.details.error_code` is one of these:

* `storage_not_approved`
* `human_review_exemption_not_approved`
* `access_transparency_not_approved`

Check for these causes. Two of them involve the `storage` and `human_review_exemption` features.

| Cause | Fix |
| ----- | ----- |
| No approved user profile ID | Check that the request carries an [approved user profile ID](https://platform.claude.com/docs/en/manage-claude/enterprise-frontier-safeguards/platforms-onboard#check-status). |
| Your own request | Don’t send your own requests through that workspace. |
| An inactive feature | If either feature is still `inactive` after a few minutes, follow the [fix for an inactive feature](https://platform.claude.com/docs/en/manage-claude/enterprise-frontier-safeguards/platforms-troubleshooting#feature-stays-inactive). |
| Continued refusals | If refusals continue a few minutes after both features are `active`, ask your account team. |

Don’t use this error to find unapproved user profiles, because some of their requests might not be refused. EFS still applies to those, and the workspace’s bucket holds their safety data.

The workspace without EFS can return `access_transparency_not_approved` too. For those requests, follow [Customers without EFS](https://platform.claude.com/docs/en/manage-claude/enterprise-frontier-safeguards/platforms-eligibility-rules#customers-without-efs).

### `storage_not_ready`

If Messages API requests return this 503 error after a workspace gets a bucket, try again in a minute. Before you send real traffic, [verify the setup](https://platform.claude.com/docs/en/manage-claude/enterprise-frontier-safeguards/platforms-onboard#test-your-setup).

### `grant_required`

You can get this error when you register a customer’s bucket with their user profile ID. Contact your Anthropic account team. Don’t retry without the user profile ID.

### `key_profile_mismatch`

You can get this error when you attach a customer’s key. If the external key’s `user_profile_id` (java: `userProfileId`; php: `userProfileID`; csharp, go: `UserProfileID`) is wrong or missing and no workspace uses the key, you can [delete the external key](https://platform.claude.com/docs/en/api/organization/external_keys/delete) and [add the customer’s key again](https://platform.claude.com/docs/en/manage-claude/enterprise-frontier-safeguards/platforms-customer-bucket-set-up#add-the-key).

## More on EFS for your customers

<CardGroup cols={2}>
  <Card title="Offer EFS to your customers" icon="shield" href="https://platform.claude.com/docs/en/manage-claude/enterprise-frontier-safeguards/platforms">
    How it works, and which path fits.
  </Card>

  <Card title="Set up your organization" icon="settings" href="https://platform.claude.com/docs/en/manage-claude/enterprise-frontier-safeguards/platforms-set-up">
    Terms, bucket, and workspaces, once.
  </Card>
</CardGroup>

## Reference

<CardGroup cols={2}>
  <Card title="Workspace and platform rules" icon="sitemap" href="https://platform.claude.com/docs/en/manage-claude/enterprise-frontier-safeguards/platforms-workspace-rules">
    Credentials, Access Transparency, and other platforms.
  </Card>

  <Card title="Status fields and events" icon="book" href="https://platform.claude.com/docs/en/manage-claude/enterprise-frontier-safeguards/platforms-status-fields-and-events">
    Status values, features, and the change event.
  </Card>
</CardGroup>