---
title: Use a customer's own bucket and key
url: https://platform.claude.com/docs/en/manage-claude/enterprise-frontier-safeguards/platforms-customer-bucket
description: When a customer should hold their own bucket and key for Enterprise Frontier Safeguards, and what their team can read in that bucket.
---

With [Enterprise Frontier Safeguards (EFS)](https://platform.claude.com/docs/en/manage-claude/enterprise-frontier-safeguards/platforms), a customer can hold their own bucket in Amazon S3 or Google Cloud Storage. A key of their own is optional.

## When to use a customer’s own bucket and key

Use a customer’s own bucket and key when you:

* Serve a customer who needs to keep safety data in their cloud account
* Serve a customer who needs to be able to revoke their key

## How a customer’s own bucket works

You send the customer’s traffic through a workspace that you link to them alone, and their team reviews their [Safety Cases](https://platform.claude.com/docs/en/manage-claude/enterprise-frontier-safeguards/flagged-cases).

Whoever holds the key can revoke it for the traffic that uses it. A failure of your key or bucket affects every customer whose traffic uses them. A failure of a customer’s key or bucket usually affects only that customer.

After a workspace uses the bucket, you can’t delete its storage destination. The customer should plan to [keep the bucket](https://platform.claude.com/docs/en/manage-claude/enterprise-frontier-safeguards/external-storage-manage?cloud=claude#change-or-stop-using-your-bucket), any key, and Anthropic’s access to both.

## What your customer can see

Your prompts and instructions in their traffic are stored, encrypted, in their bucket as [Sealed Safety Data](https://platform.claude.com/docs/en/manage-claude/enterprise-frontier-safeguards/customer-owned-storage#what-is-stored), which their team can’t read. Their team can read the bucket’s Transcripts (readable copies of prompts and responses) and Safety Cases, which show part of that text.

<Warning>
  A customer who holds the bucket and sends requests might infer text that you add to those requests, even with no Safety Case. That includes your system prompt, tool definitions, and tool results. Keep secrets out of that text.
</Warning>

Three rules apply to Transcripts:

* Their bucket receives Transcripts only for requests that lead to a Safety Case.
* Transcripts show Claude’s responses, tool calls with their results, and user messages, including text that you add to them.
* On Claude Platform, Transcripts leave out your system prompt, tool definitions, MCP server definitions, and output schemas.

To keep your prompts from a customer, hold the bucket yourself.

<CardGroup cols={1}>
  <Card title="Set up a customer’s own bucket and key" icon="rocket" href="https://platform.claude.com/docs/en/manage-claude/enterprise-frontier-safeguards/platforms-customer-bucket-set-up">
    A workspace linked to your customer, with their bucket and any key attached.
  </Card>
</CardGroup>

## Reference

<CardGroup cols={2}>
  <Card title="Bucket lookup and setup files" icon="file" href="https://platform.claude.com/docs/en/manage-claude/enterprise-frontier-safeguards/platforms-customer-bucket-setup-files">
    Find buckets, reuse a linked workspace, and review the files.
  </Card>

  <Card title="Workspace and platform rules" icon="sitemap" href="https://platform.claude.com/docs/en/manage-claude/enterprise-frontier-safeguards/platforms-workspace-rules">
    Credentials, Access Transparency, and other platforms.
  </Card>
</CardGroup>

## Related topics

<CardGroup cols={2}>
  <Card title="Onboard a customer" icon="check" href="https://platform.claude.com/docs/en/manage-claude/enterprise-frontier-safeguards/platforms-onboard">
    Get a customer’s user profile approved.
  </Card>

  <Card title="Manage customers" icon="sliders" href="https://platform.claude.com/docs/en/manage-claude/enterprise-frontier-safeguards/platforms-manage-customers">
    Approvals, Safety Cases, and failures.
  </Card>
</CardGroup>