---
title: Customer-held bucket lookup, linked workspaces, and setup files
url: https://platform.claude.com/docs/en/manage-claude/enterprise-frontier-safeguards/platforms-customer-bucket-setup-files
description: Look up a customer's registered buckets, turn on Enterprise Frontier Safeguards in a workspace already linked to a customer, and review the Amazon S3 setup files.
---

This page lists the bucket lookup, linked workspace rules, and setup files for a [customer-held bucket and key](https://platform.claude.com/docs/en/manage-claude/enterprise-frontier-safeguards/platforms-customer-bucket) with [Enterprise Frontier Safeguards (EFS)](https://platform.claude.com/docs/en/manage-claude/enterprise-frontier-safeguards/platforms).

## A customer’s buckets

To list a customer’s registered buckets, call `GET /v1/organizations/external_storage` with a credential from [Authenticate your requests](https://platform.claude.com/docs/en/manage-claude/enterprise-frontier-safeguards/external-storage?cloud=claude\&method=api#api-authenticate). The Admin API calls these buckets External Storage. Filter by up to 10 IDs with `user_profile_ids[]` (python, typescript, ruby: `user_profile_ids`; csharp: `UserProfileIds`; go: `UserProfileIDs`; java: `.addUserProfileId()`; php: `userProfileIDs`; cli: `--user-profile-id`; rust: `.user_profile_ids()`):

<CodeGroup>
  <CodeGroupItem>
    This request sends a Console Admin API key from `$ANTHROPIC_ADMIN_KEY`.

    ```bash cURL
    # --globoff stops curl from reading the brackets as a pattern.
    curl --globoff "https://api.anthropic.com/v1/organizations/external_storage?user_profile_ids[]=uprof_011CZkZCu8hGbp5mYRQgUmz9" \
      -H "x-api-key: $ANTHROPIC_ADMIN_KEY" \
      -H "anthropic-version: 2026-10-21" \
      -H "anthropic-beta: efs-2026-10-01"
    ```
  </CodeGroupItem>

  ```bash CLI
  ant beta:organization:external-storage list \
    --user-profile-id uprof_011CZkZCu8hGbp5mYRQgUmz9
  ```

  ```python Python
  client = anthropic.Anthropic()

  storages = client.beta.organization.external_storage.list(
      user_profile_ids=["uprof_011CZkZCu8hGbp5mYRQgUmz9"],
  )

  for storage in storages:
      print(storage.id)
  ```

  ```typescript TypeScript
  const client = new Anthropic();

  const storages = await client.beta.organization.externalStorage.list({
    user_profile_ids: ["uprof_011CZkZCu8hGbp5mYRQgUmz9"]
  });

  for await (const storage of storages) {
    console.log(storage.id);
  }
  ```

  ```csharp C#
  AnthropicClient client = new();

  var page = await client.Beta.Organization.ExternalStorage.List(new()
  {
      UserProfileIds = ["uprof_011CZkZCu8hGbp5mYRQgUmz9"],
  });

  await foreach (var storage in page.Paginate())
  {
      Console.WriteLine(storage.ID);
  }
  ```

  ```go Go
  client := anthropic.NewClient()

  storages := client.Beta.Organization.ExternalStorage.ListAutoPaging(
  	context.Background(),
  	anthropic.BetaOrganizationExternalStorageListParams{
  		UserProfileIDs: []string{"uprof_011CZkZCu8hGbp5mYRQgUmz9"},
  	},
  )

  for storages.Next() {
  	fmt.Println(storages.Current().ID)
  }
  if err := storages.Err(); err != nil {
  	log.Fatal(err)
  }
  ```

  ```java Java
  import com.anthropic.models.beta.organization.externalstorage.ExternalStorageListParams;

  void main() {
      AnthropicClient client = AnthropicOkHttpClient.fromEnv();

      var params = ExternalStorageListParams.builder()
          .addUserProfileId("uprof_011CZkZCu8hGbp5mYRQgUmz9")
          .build();
      var storages = client.beta().organization().externalStorage().list(params);

      for (var storage : storages.autoPager()) {
          IO.println(storage.id());
      }
  }
  ```

  ```php PHP
  $client = new Client();

  $storages = $client->beta->organization->externalStorage->list(
      userProfileIDs: ['uprof_011CZkZCu8hGbp5mYRQgUmz9'],
  );

  foreach ($storages->pagingEachItem() as $storage) {
      echo "{$storage->id}\n";
  }
  ```

  ```ruby Ruby
  client = Anthropic::Client.new

  storages = client.beta.organization.external_storage.list(
    user_profile_ids: ["uprof_011CZkZCu8hGbp5mYRQgUmz9"]
  )

  storages.auto_paging_each do |storage|
    puts storage.id
  end
  ```

  ```rust Rust
  // cargo add anthropic --features admin
  let client = Client::from_env()?;

  let params =
      ExternalStorageListParams::new().user_profile_ids(["uprof_011CZkZCu8hGbp5mYRQgUmz9"]);
  let external_storage = client.beta().organization().external_storage();
  let mut storages = external_storage.list(params).auto_pager();

  while let Some(storage) = storages.try_next().await? {
      println!("{}", storage.id);
  }
  ```
</CodeGroup>

An empty entry in that filter matches storage you hold yourself.

## Workspaces already linked to a customer

A [linked workspace](https://platform.claude.com/docs/en/manage-claude/enterprise-frontier-safeguards/platforms-customer-bucket-set-up#link-a-workspace) is tied to one customer’s user profile.

<Warning>
  If the customer uses a key, send no request through the workspace, even a test request, until the key is attached.
</Warning>

If the workspace is on [Legacy zero data retention (Legacy ZDR)](https://platform.claude.com/docs/en/manage-claude/enterprise-frontier-safeguards/faq#glossary), you can’t turn on EFS for it. [Create a new linked workspace](https://platform.claude.com/docs/en/manage-claude/enterprise-frontier-safeguards/platforms-customer-bucket-set-up#link-a-workspace) for the customer and move their traffic to it.

Otherwise, turn on EFS in the linked workspace with the Admin API and a credential from [Authenticate your requests](https://platform.claude.com/docs/en/manage-claude/enterprise-frontier-safeguards/external-storage?cloud=claude\&method=api#api-authenticate) that can attach storage:

<Steps>
  <Step title="Check what changes">
    Read [what turning on EFS changes](https://platform.claude.com/docs/en/manage-claude/enterprise-frontier-safeguards/platforms-set-up#set-up-key-and-bucket). If the workspace carries traffic, also read [When and where Access Transparency turns on](https://platform.claude.com/docs/en/manage-claude/enterprise-frontier-safeguards/platforms-workspace-rules#when-it-turns-on).
  </Step>

  <Step title="Attach the bucket">
    In one request, attach the bucket and [turn off Anthropic Human Review](https://platform.claude.com/docs/en/manage-claude/enterprise-frontier-safeguards/human-review-and-access-transparency#turn-off-anthropic-human-review), as [Attach your bucket to a workspace](https://platform.claude.com/docs/en/manage-claude/enterprise-frontier-safeguards/external-storage?cloud=claude\&method=api#api-attach) describes. In that request, set `transcripts_storage` (java, php: `transcriptsStorage`; csharp, go: `TranscriptsStorage`) to the same bucket as `safeguards_storage` (java, php: `safeguardsStorage`; csharp, go: `SafeguardsStorage`). If the request returns `baa_confirmation_required`, [create a new linked workspace in the Claude Console](https://platform.claude.com/docs/en/manage-claude/enterprise-frontier-safeguards/platforms-customer-bucket-set-up?method=console#console-workspace) instead.
  </Step>

  <Step title="Attach any key">
    If the customer uses a key, attach it in that request or a later one, as the last step of [Create, validate, and attach the key](https://platform.claude.com/docs/en/manage-claude/cmek-admin-api#create-validate-attach) shows.
  </Step>
</Steps>

## Amazon S3 setup files

These copies of the seven-role CloudFormation template and Terraform file are for review only. They show each role’s full policy. Your customer runs only the file from the **Connect storage** dialog box’s [Create in AWS](https://platform.claude.com/docs/en/manage-claude/enterprise-frontier-safeguards/external-storage?cloud=claude#create-in-aws) step. That step’s commands already carry your organization ID and the customer’s user profile ID.

<Warning>
  The copies show `o-xxxxxxxxxx` in place of Anthropic’s AWS organization ID, and a setup made from them fails **Test setup**. Don’t deploy them or copy a trust policy from them, even though both files’ headers say how to deploy.
</Warning>

[Template reference](https://platform.claude.com/docs/en/manage-claude/enterprise-frontier-safeguards/external-storage?cloud=claude#template-reference) names the value you can set in the dialog box’s file.

<Tabs>
  <Tab title="CloudFormation template">
    <File filename="customer-bucket-setup.yaml">
      ```yaml
      # A copy for reading, from Anthropic's documentation. Don't deploy it: o-xxxxxxxxxx stands in for Anthropic's AWS organization ID. Use the file that the Claude Console gives you.
      ---
      # Anthropic storage setup (CloudFormation): one bucket for retained data,
      # transcripts and review files.
      # Documentation:
      # https://platform.claude.com/docs/en/manage-claude/enterprise-frontier-safeguards/external-storage
      #
      # Deploy it as one stack in us-east-1. If the Console shows another region, use
      # that one in the command: a bucket in any region but the one entered in the
      # Console fails "Test setup". Deploy the file as it is. The lines below are one
      # command; join them to run it:
      #   aws cloudformation deploy --stack-name anthropic-storage-<RoleDigest value>
      #     --region us-east-1 --template-file <this file>
      #     --capabilities CAPABILITY_NAMED_IAM
      #     --parameter-overrides OrganizationId=... BucketName=... RoleDigest=...
      # The Console's command is this one with your values filled in, and it may add
      # options. If you have no command from the Console, put the organization id, a
      # new bucket name and the RoleDigest for that bucket in place of "...".
      # Then press "Test setup" in the Console.
      #
      # If another company gave you the OrganizationId, add to the end of the command
      # UserProfileId=<your user profile ID, which that company has>. Before you
      # deploy, give that company your AWS account's ID, the bucket's name and the AWS
      # region. Afterwards, tell it that you have deployed: it, not you, presses
      # "Test setup". Where this file speaks of the Console or sends you to Anthropic,
      # turn to that company.
      # If you deploy this for one of your own customers, add that customer's
      # UserProfileId in the same way. If your copy already has a UserProfileId
      # written in, pass that same value in the command.
      #
      # To get RoleDigest, fill in this bash or zsh command. With a UserProfileId,
      # you must. If you need none, leave out <UserProfileId> and the colon before
      # it. On a Mac with no sha256sum, use shasum -a 256.
      #   printf %s 'anthropic-efs:<OrganizationId>:<UserProfileId>/<BucketName>' |
      #     sha256sum | cut -c1-20
      #
      # "Test setup", and later checks, read the bucket's configuration, try the
      # roles (some tries are meant to be refused), and write, read and delete one
      # small test object under verify/ or safeguards-data/verify/.
      # The check for transcripts writes and deletes one under transcripts/test-setup/.
      #
      # TranscriptsExpiryDays and ReviewExpiryDays have defaults. To set the second,
      # see its Description and add ReviewExpiryDays=<days> to --parameter-overrides.
      # To update the stack, rerun your command with its --parameter-overrides part:
      # a parameter left out keeps its old value, even if this file has another.
      # An error about Fn::Select means that the stack is not named
      # anthropic-storage-<RoleDigest value>. Nothing changed: use the right value in
      # both places. A stack with another name cannot take this file: keep it as it
      # is and contact Anthropic.
      # To correct RoleDigest before "Test setup" has passed, delete the stack and its
      # unused bucket, then deploy again. Later, changing BucketName, OrganizationId
      # or UserProfileId cuts off Anthropic's access to that bucket.
      # To end Anthropic's access, first read "Stop using your bucket" in the
      # documentation, then delete the stack. The bucket, its policy, its lifecycle
      # rules and the key stay. Retained data stays until you delete it.
      #
      # The bucket policy refuses every IAM role whose name starts with
      # anthropic-efs-, except roles in this AWS account with no path whose names
      # start with anthropic-efs-<RoleDigest value>-. If a role of yours needs the
      # bucket, such as the role that deploys this file, keep anthropic-efs- out of
      # its name and path.
      #
      # Do not edit the bucket configuration, the bucket policy, the key's policy, the
      # roles or their policies after deploying, except to set ReviewExpiryDays. Keep
      # the lifecycle rules below as written: a bucket that lacks one of the required
      # rules, or adds an expiry rule, fails "Test setup" or a later check.
      #
      # The role descriptions below name the folders at the top of the bucket; each
      # grant and rule for retained data holds under safeguards-data/ too.
      # Transcripts are under transcripts/. Review files are under review-cases/,
      # review-responses/, review-summaries/ and review-notices/.
      #
      # Every stack has all seven roles, used or not, so that a later choice of what
      # to keep in this bucket needs no update to the stack.
      #
      # When this file was written, Anthropic did not use the statements
      # ListUnfinishedMultipartUploads, ReadInventoryManifests, ListInventoryReports,
      # ReadBucketTags, ReadIntelligentTieringConfiguration and DescribeBucketKey.
      # They are there so that a later use needs no update.
      #
      # To let your own users read transcripts and review files, allow them, in their
      # own IAM policies, s3:GetObject under transcripts/ and the review folders,
      # s3:ListBucket limited to those folders by an s3:prefix condition, and
      # kms:Decrypt on the key. The key also encrypts the files of retained data, so
      # give them no S3 grant on other folders. Nothing in this stack needs to change
      # for that. To read a file's earlier versions, they also need
      # s3:GetObjectVersion and s3:ListBucketVersions, with the same limits. To write
      # responses, they also need s3:PutObject on review-responses/* and
      # kms:GenerateDataKey and kms:Decrypt on the key. Write responses under
      # review-responses/ with the bucket's default encryption: Anthropic cannot read
      # one under another KMS key.
      #
      # Anyone in this AWS account who can create IAM roles, or has wide S3 and KMS
      # rights, can read transcripts, review files and file metadata, delete files and
      # cut off Anthropic's access. Weigh that before you share the account.
      #
      # To record each delete that a role makes, turn on CloudTrail data events for
      # this bucket: an event names the role and its source identity. Lifecycle
      # expiry is not in those events.

      AWSTemplateFormatVersion: "2010-09-09"
      Description: >-
        Customer-managed storage for retained data, transcripts and review files: the
        bucket, its KMS key, and the roles Anthropic assumes to write, read, maintain,
        purge and verify retained data, to write and delete transcripts, to write and
        delete review cases, summaries and notices, and to read cases and your
        responses. No role can write, change or delete your responses.

      Metadata:
        AWS::CloudFormation::Interface:
          ParameterGroups:
            - Label:
                default: Values you are given
              Parameters:
                - OrganizationId
                - UserProfileId
                - RoleDigest
            - Label:
                default: Your choices
              Parameters:
                - BucketName
            - Label:
                default: Values with a default
              Parameters:
                - TranscriptsExpiryDays
                - ReviewExpiryDays

      Parameters:
        OrganizationId:
          Type: String
          Description: >-
            The Anthropic organization id, not your AWS Organizations id, exactly as
            you were given it: 1 to 128 lower-case letters, digits, ".", "_" and "-",
            starting and ending with a letter or digit (a lower-case hyphenated UUID
            is one). The roles require an external id made from this value on every
            assume-role call, so with any other value Anthropic cannot use the roles.
          AllowedPattern: "^[a-z0-9]([a-z0-9._-]{0,126}[a-z0-9])?$"
          ConstraintDescription: >-
            1 to 128 lower-case letters, digits, ".", "_" and "-", starting and
            ending with a letter or digit
        UserProfileId:
          Type: String
          Default: ""
          Description: >-
            Leave this empty unless the bucket is for one customer of a company
            that offers Claude to its own customers. For such a bucket, enter that
            customer's user profile ID, which starts with "uprof_" and which that
            company has, and do not deploy without it. With a value, the roles
            accept only the calls that Anthropic makes for that customer. Left
            empty, they accept the calls that it makes for the whole organization
            that the OrganizationId names, which can include that company's other
            customers. That company registers the bucket and tests the setup:
            before the deploy it needs the AWS account's ID, the bucket's name and
            the AWS region, and afterwards it needs to be told that the deploy is
            done.
          AllowedPattern: "^(uprof_[A-Za-z0-9_]{1,58})?$"
          ConstraintDescription: >-
            empty, or "uprof_" followed by 1 to 58 letters, digits and "_"
        RoleDigest:
          Type: String
          Description: >-
            The 20 characters that make this stack's role names its own. The value
            belongs to one organization id, user profile ID and bucket name. Take it
            from the printf command at the top of this file or, with no user profile
            ID, the Console's. With any other value Anthropic cannot find the roles.
          AllowedPattern: "^[0-9a-f]{20}$"
          ConstraintDescription: 20 characters, each a digit or a lower-case letter from a to f
        BucketName:
          Type: String
          Description: >-
            The name of the bucket this template creates in your
            account: lower-case letters, digits and hyphens, no dots. If you got
            this file from the Claude Console, it is the name you entered there.
            If another company registers the bucket for you, it is the name that
            you gave that company.
          AllowedPattern: "^[a-z0-9][a-z0-9-]{1,61}[a-z0-9]$"
          ConstraintDescription: an S3 bucket name of lower-case letters, digits and hyphens
        TranscriptsExpiryDays:
          Type: String
          Default: "28"
          Description: >-
            The number of days after which a transcript expires. A review summary
            expires after the same number of days, or after ReviewExpiryDays if that
            is shorter. Keep the default unless Anthropic gives you another number.
            An expired file becomes a noncurrent version, which expires 3 days
            later. S3 rounds each step up to the next midnight UTC and removes what
            has expired in the background, so removal can lag.
          AllowedPattern: "^([1-9]|1[0-9]|2[0-8])$"
          ConstraintDescription: a whole number of days from 1 to 28
        ReviewExpiryDays:
          Type: String
          Default: "2555"
          Description: >-
            The number of days after which a review file expires, counted from the
            time it is written or replaced. Review files are cases, summaries,
            notices and your own responses. The default is about 7 years. You can
            set another number, up to 9999. Set it at least 8 days longer than
            the time to respond to a case (ask Anthropic for it): a file expires
            even if its review is not complete. A new number also applies to the
            files already in the bucket, so a lower number can expire older files
            and remove earlier versions.
            Every object whose name starts with review- expires; a summary expires
            after TranscriptsExpiryDays if that is shorter. An expired, replaced or
            deleted file stays as a noncurrent version for the same number of days
            again (at most 3 for a summary), so you can read a case's earlier
            versions. To remove a file at once, delete all its versions.
          AllowedPattern: "^[1-9][0-9]{0,3}$"
          ConstraintDescription: a whole number of days from 1 to 9999

      Conditions:
        HasUserProfileId:
          Fn::Not:
            - Fn::Equals:
                - Ref: UserProfileId
                - ""
        NamedAfterDigest: {"Fn::Equals": [{"Ref": "AWS::StackName"}, {"Fn::Sub": "anthropic-storage-${RoleDigest}"}]}

      Resources:

        # The KMS key that encrypts the bucket.
        RetentionKey:
          Type: AWS::KMS::Key
          DependsOn: StackNameCheck
          DeletionPolicy: RetainExceptOnCreate
          UpdateReplacePolicy: Retain
          Properties:
            Description:
              Fn::Sub: "Encryption key for the bucket ${BucketName}"
            Enabled: true
            EnableKeyRotation: true
            KeySpec: SYMMETRIC_DEFAULT
            KeyUsage: ENCRYPT_DECRYPT
            KeyPolicy:
              Version: "2012-10-17"
              Statement:
                - Sid: AccountRootAdministersTheKey
                  Effect: Allow
                  Principal:
                    AWS: {"Fn::Sub": "arn:${AWS::Partition}:iam::${AWS::AccountId}:root"}
                  Action: "kms:*"
                  Resource: "*"
                - Sid: S3InventoryEncryptsReportsWithTheKey
                  Effect: Allow
                  Principal:
                    Service: s3.amazonaws.com
                  Action: kms:GenerateDataKey
                  Resource: "*"
                  Condition:
                    StringEquals:
                      aws:SourceAccount:
                        Ref: AWS::AccountId
                    ArnLike:
                      aws:SourceArn: {"Fn::Sub": "arn:${AWS::Partition}:s3:::${BucketName}"}

        # The bucket.
        RetentionBucket:
          Type: AWS::S3::Bucket
          DeletionPolicy: RetainExceptOnCreate
          UpdateReplacePolicy: Retain
          Properties:
            BucketName:
              Ref: BucketName
            Tags:
              - Key: anthropic-efs-template-version
                Value: "2"
            VersioningConfiguration:
              Status: Enabled
            OwnershipControls:
              Rules:
                - ObjectOwnership: BucketOwnerEnforced
            PublicAccessBlockConfiguration:
              BlockPublicAcls: true
              BlockPublicPolicy: true
              IgnorePublicAcls: true
              RestrictPublicBuckets: true
            BucketEncryption:
              ServerSideEncryptionConfiguration:
                - BucketKeyEnabled: true
                  ServerSideEncryptionByDefault:
                    SSEAlgorithm: aws:kms
                    KMSMasterKeyID: {"Fn::GetAtt": [RetentionKey, Arn]}
            LifecycleConfiguration:
              Rules:
                - Id: anthropic-slab-noncurrent-expiry
                  Status: Enabled
                  Prefix: slab/
                  NoncurrentVersionExpiration:
                    NoncurrentDays: 3
                - Id: anthropic-media-noncurrent-expiry
                  Status: Enabled
                  Prefix: media/
                  NoncurrentVersionExpiration:
                    NoncurrentDays: 3
                - Id: anthropic-abort-incomplete-multipart
                  Status: Enabled
                  AbortIncompleteMultipartUpload:
                    DaysAfterInitiation: 7
                - Id: anthropic-inventory-report-expiry
                  Status: Enabled
                  Prefix: inventory/
                  ExpirationInDays: 14
                  NoncurrentVersionExpiration:
                    NoncurrentDays: 3
                - Id: anthropic-expire-delete-markers
                  Status: Enabled
                  ExpiredObjectDeleteMarker: true
                - Id: anthropic-efs-transcripts-expiry
                  Status: Enabled
                  Prefix: transcripts/
                  ExpirationInDays:
                    Ref: TranscriptsExpiryDays
                  NoncurrentVersionExpiration:
                    NoncurrentDays: 3
                - Id: anthropic-efs-review-expiry
                  Status: Enabled
                  Prefix: review-
                  ExpirationInDays:
                    Ref: ReviewExpiryDays
                  NoncurrentVersionExpiration:
                    NoncurrentDays:
                      Ref: ReviewExpiryDays
                - Id: anthropic-efs-review-summaries-expiry
                  Status: Enabled
                  Prefix: review-summaries/
                  ExpirationInDays:
                    Ref: TranscriptsExpiryDays
                  NoncurrentVersionExpiration:
                    NoncurrentDays: 3
                - Id: anthropic-safeguards-slab-noncurrent-expiry
                  Status: Enabled
                  Prefix: safeguards-data/slab/
                  NoncurrentVersionExpiration:
                    NoncurrentDays: 3
                - Id: anthropic-safeguards-media-noncurrent-expiry
                  Status: Enabled
                  Prefix: safeguards-data/media/
                  NoncurrentVersionExpiration:
                    NoncurrentDays: 3
                - Id: anthropic-safeguards-inventory-report-expiry
                  Status: Enabled
                  Prefix: safeguards-data/inventory/
                  ExpirationInDays: 14
                  NoncurrentVersionExpiration:
                    NoncurrentDays: 3
            InventoryConfigurations:
              - Id: anthropic-slab
                Enabled: true
                Prefix: slab/
                IncludedObjectVersions: All
                ScheduleFrequency: Daily
                OptionalFields: [Size, LastModifiedDate, ETag, StorageClass, IsMultipartUploaded, EncryptionStatus]
                Destination:
                  BucketAccountId:
                    Ref: AWS::AccountId
                  BucketArn: {"Fn::Sub": "arn:${AWS::Partition}:s3:::${BucketName}"}
                  Format: Parquet
                  Prefix: inventory
              - Id: anthropic-media
                Enabled: true
                Prefix: media/
                IncludedObjectVersions: All
                ScheduleFrequency: Daily
                OptionalFields: [Size, LastModifiedDate, ETag, StorageClass, IsMultipartUploaded, EncryptionStatus]
                Destination:
                  BucketAccountId:
                    Ref: AWS::AccountId
                  BucketArn: {"Fn::Sub": "arn:${AWS::Partition}:s3:::${BucketName}"}
                  Format: Parquet
                  Prefix: inventory
              - Id: anthropic-safeguards-slab
                Enabled: true
                Prefix: safeguards-data/slab/
                IncludedObjectVersions: All
                ScheduleFrequency: Daily
                OptionalFields: [Size, LastModifiedDate, ETag, StorageClass, IsMultipartUploaded, EncryptionStatus]
                Destination:
                  BucketAccountId:
                    Ref: AWS::AccountId
                  BucketArn: {"Fn::Sub": "arn:${AWS::Partition}:s3:::${BucketName}"}
                  Format: Parquet
                  Prefix: safeguards-data/inventory
              - Id: anthropic-safeguards-media
                Enabled: true
                Prefix: safeguards-data/media/
                IncludedObjectVersions: All
                ScheduleFrequency: Daily
                OptionalFields: [Size, LastModifiedDate, ETag, StorageClass, IsMultipartUploaded, EncryptionStatus]
                Destination:
                  BucketAccountId:
                    Ref: AWS::AccountId
                  BucketArn: {"Fn::Sub": "arn:${AWS::Partition}:s3:::${BucketName}"}
                  Format: Parquet
                  Prefix: safeguards-data/inventory

        # The bucket policy. While NobodyHardDeletesSlabVersions stands, no request can
        # permanently delete a version under slab/ or safeguards-data/slab/; the
        # lifecycle rules still remove versions. To empty the bucket, remove that
        # statement first.
        RetentionBucketPolicy:
          Type: AWS::S3::BucketPolicy
          DeletionPolicy: RetainExceptOnCreate
          UpdateReplacePolicy: Retain
          Properties:
            Bucket:
              Ref: RetentionBucket
            PolicyDocument:
              Version: "2012-10-17"
              Statement:
                - Sid: NobodyHardDeletesSlabVersions
                  Effect: Deny
                  Principal: "*"
                  Action: s3:DeleteObjectVersion
                  Resource:
                    - Fn::Sub: "${RetentionBucket.Arn}/slab/*"
                    - Fn::Sub: "${RetentionBucket.Arn}/safeguards-data/slab/*"
                # The next two statements refuse IAM roles named anthropic-efs-*, except roles
                # in this AWS account with no path that fit the pattern under ArnNotLike.
                - Sid: OnlyThisStacksAnthropicRoles
                  Effect: Deny
                  Principal: "*"
                  Action: "s3:*"
                  Resource:
                    - Fn::Sub: "${RetentionBucket.Arn}"
                    - Fn::Sub: "${RetentionBucket.Arn}/*"
                  Condition:
                    ArnLike:
                      aws:PrincipalArn: {"Fn::Sub": "arn:${AWS::Partition}:iam::*:role/anthropic-efs-*"}
                    ArnNotLike:
                      aws:PrincipalArn: {"Fn::Sub": "arn:${AWS::Partition}:iam::${AWS::AccountId}:role/anthropic-efs-${RoleDigest}-*"}
                - Sid: NoAnthropicRoleUnderAPath
                  Effect: Deny
                  Principal: "*"
                  Action: "s3:*"
                  Resource:
                    - Fn::Sub: "${RetentionBucket.Arn}"
                    - Fn::Sub: "${RetentionBucket.Arn}/*"
                  Condition:
                    ArnLike:
                      aws:PrincipalArn: {"Fn::Sub": "arn:${AWS::Partition}:iam::*:role/*/anthropic-efs-*"}
                - Sid: RequireTls
                  Effect: Deny
                  Principal: "*"
                  Action: "s3:*"
                  Resource:
                    - Fn::Sub: "${RetentionBucket.Arn}"
                    - Fn::Sub: "${RetentionBucket.Arn}/*"
                  Condition:
                    Bool:
                      aws:SecureTransport: "false"
                - Sid: S3DeliversInventoryReports
                  Effect: Allow
                  Principal:
                    Service: s3.amazonaws.com
                  Action: s3:PutObject
                  Resource:
                    - Fn::Sub: "${RetentionBucket.Arn}/inventory/*"
                    - Fn::Sub: "${RetentionBucket.Arn}/safeguards-data/inventory/*"
                  Condition:
                    StringEquals:
                      aws:SourceAccount:
                        Ref: AWS::AccountId
                      s3:x-amz-acl: bucket-owner-full-control
                    ArnLike:
                      aws:SourceArn: {"Fn::Sub": "${RetentionBucket.Arn}"}

        # The role for writing.
        IngestRole:
          Type: AWS::IAM::Role
          Properties:
            RoleName:
              Fn::Sub: "anthropic-efs-${RoleDigest}-ingest"
            Description: Anthropic writes retained data under slab/ and media/ through this role.
            AssumeRolePolicyDocument:
              Version: "2012-10-17"
              Statement:
                - Sid: AnthropicRolesAssumeWithExternalIdAndPurpose
                  Effect: Allow
                  Principal: {"AWS": "arn:aws:iam::804820989669:root"}
                  Action: sts:AssumeRole
                  Condition:
                    StringEquals:
                      aws:PrincipalOrgID: o-xxxxxxxxxx
                      sts:ExternalId: {"Fn::If": [HasUserProfileId, {"Fn::Sub": "anthropic-efs:${OrganizationId}:${UserProfileId}"}, {"Fn::Sub": "anthropic-efs:${OrganizationId}"}]}
                      sts:SourceIdentity: [anthropic-efs-ingest]
                    ArnLike: {"aws:PrincipalArn": "arn:aws:iam::804820989669:role/anthropic-storage-broker-*"}
                - Sid: AnthropicRolesNameTheirPurpose
                  Effect: Allow
                  Principal: {"AWS": "arn:aws:iam::804820989669:root"}
                  Action: sts:SetSourceIdentity
                  Condition:
                    StringEquals:
                      aws:PrincipalOrgID: o-xxxxxxxxxx
                      sts:SourceIdentity: [anthropic-efs-ingest]
                    ArnLike: {"aws:PrincipalArn": "arn:aws:iam::804820989669:role/anthropic-storage-broker-*"}
            Policies:
              - PolicyName: anthropic-ingest
                PolicyDocument:
                  Version: "2012-10-17"
                  Statement:
                    - Sid: WriteSlabAndMedia
                      Effect: Allow
                      Action: ["s3:PutObject", "s3:AbortMultipartUpload", "s3:ListMultipartUploadParts"]
                      Resource:
                        - Fn::Sub: "${RetentionBucket.Arn}/slab/*"
                        - Fn::Sub: "${RetentionBucket.Arn}/safeguards-data/slab/*"
                        - Fn::Sub: "${RetentionBucket.Arn}/media/*"
                        - Fn::Sub: "${RetentionBucket.Arn}/safeguards-data/media/*"
                    - Sid: EncryptThroughS3
                      Effect: Allow
                      Action: ["kms:GenerateDataKey", "kms:Decrypt"]
                      Resource: {"Fn::GetAtt": [RetentionKey, Arn]}
                      Condition:
                        StringEquals:
                          kms:ViaService: {"Fn::Sub": "s3.${AWS::Region}.${AWS::URLSuffix}"}

        # The role for reading.
        ReadRole:
          Type: AWS::IAM::Role
          Properties:
            RoleName:
              Fn::Sub: "anthropic-efs-${RoleDigest}-read"
            Description: Anthropic reads under slab/, media/ and slab-manifest/ through this role, and lists those three prefixes.
            AssumeRolePolicyDocument:
              Version: "2012-10-17"
              Statement:
                - Sid: AnthropicRolesAssumeWithExternalIdAndPurpose
                  Effect: Allow
                  Principal: {"AWS": "arn:aws:iam::804820989669:root"}
                  Action: sts:AssumeRole
                  Condition:
                    StringEquals:
                      aws:PrincipalOrgID: o-xxxxxxxxxx
                      sts:ExternalId: {"Fn::If": [HasUserProfileId, {"Fn::Sub": "anthropic-efs:${OrganizationId}:${UserProfileId}"}, {"Fn::Sub": "anthropic-efs:${OrganizationId}"}]}
                      sts:SourceIdentity: [anthropic-efs-read]
                    ArnLike: {"aws:PrincipalArn": "arn:aws:iam::804820989669:role/anthropic-storage-broker-*"}
                - Sid: AnthropicRolesNameTheirPurpose
                  Effect: Allow
                  Principal: {"AWS": "arn:aws:iam::804820989669:root"}
                  Action: sts:SetSourceIdentity
                  Condition:
                    StringEquals:
                      aws:PrincipalOrgID: o-xxxxxxxxxx
                      sts:SourceIdentity: [anthropic-efs-read]
                    ArnLike: {"aws:PrincipalArn": "arn:aws:iam::804820989669:role/anthropic-storage-broker-*"}
            Policies:
              - PolicyName: anthropic-read
                PolicyDocument:
                  Version: "2012-10-17"
                  Statement:
                    - Sid: ReadRetentionPrefixes
                      Effect: Allow
                      Action: ["s3:GetObject", "s3:GetObjectVersion"]
                      Resource:
                        - Fn::Sub: "${RetentionBucket.Arn}/slab/*"
                        - Fn::Sub: "${RetentionBucket.Arn}/safeguards-data/slab/*"
                        - Fn::Sub: "${RetentionBucket.Arn}/media/*"
                        - Fn::Sub: "${RetentionBucket.Arn}/safeguards-data/media/*"
                        - Fn::Sub: "${RetentionBucket.Arn}/slab-manifest/*"
                        - Fn::Sub: "${RetentionBucket.Arn}/safeguards-data/slab-manifest/*"
                    - Sid: ListRetentionPrefixes
                      Effect: Allow
                      Action: ["s3:ListBucket", "s3:ListBucketVersions"]
                      Resource: {"Fn::Sub": "${RetentionBucket.Arn}"}
                      Condition:
                        StringLike:
                          s3:prefix: ["slab/*", "safeguards-data/slab/*", "media/*", "safeguards-data/media/*", "slab-manifest/*", "safeguards-data/slab-manifest/*"]
                    - Sid: DecryptThroughS3
                      Effect: Allow
                      Action: ["kms:Decrypt"]
                      Resource: {"Fn::GetAtt": [RetentionKey, Arn]}
                      Condition:
                        StringEquals:
                          kms:ViaService: {"Fn::Sub": "s3.${AWS::Region}.${AWS::URLSuffix}"}

        # The role for maintenance.
        MaintenanceRole:
          Type: AWS::IAM::Role
          Properties:
            RoleName:
              Fn::Sub: "anthropic-efs-${RoleDigest}-maintenance"
            Description: Anthropic's maintenance reads, writes and soft-deletes objects under slab/, media/ and slab-manifest/ through this role, and reads the bucket's inventory reports under inventory/; it never removes an object version.
            AssumeRolePolicyDocument:
              Version: "2012-10-17"
              Statement:
                - Sid: AnthropicRolesAssumeWithExternalIdAndPurpose
                  Effect: Allow
                  Principal: {"AWS": "arn:aws:iam::804820989669:root"}
                  Action: sts:AssumeRole
                  Condition:
                    StringEquals:
                      aws:PrincipalOrgID: o-xxxxxxxxxx
                      sts:ExternalId: {"Fn::If": [HasUserProfileId, {"Fn::Sub": "anthropic-efs:${OrganizationId}:${UserProfileId}"}, {"Fn::Sub": "anthropic-efs:${OrganizationId}"}]}
                      sts:SourceIdentity: [anthropic-efs-maint-manifest, anthropic-efs-maint-rewrite, anthropic-efs-maint-reclaim, anthropic-efs-maint-backstop]
                    ArnLike: {"aws:PrincipalArn": "arn:aws:iam::804820989669:role/anthropic-storage-broker-*"}
                - Sid: AnthropicRolesNameTheirPurpose
                  Effect: Allow
                  Principal: {"AWS": "arn:aws:iam::804820989669:root"}
                  Action: sts:SetSourceIdentity
                  Condition:
                    StringEquals:
                      aws:PrincipalOrgID: o-xxxxxxxxxx
                      sts:SourceIdentity: [anthropic-efs-maint-manifest, anthropic-efs-maint-rewrite, anthropic-efs-maint-reclaim, anthropic-efs-maint-backstop]
                    ArnLike: {"aws:PrincipalArn": "arn:aws:iam::804820989669:role/anthropic-storage-broker-*"}
            Policies:
              - PolicyName: anthropic-maintenance
                PolicyDocument:
                  Version: "2012-10-17"
                  Statement:
                    - Sid: ReadWriteSoftDeleteRetentionPrefixes
                      Effect: Allow
                      Action: ["s3:GetObject", "s3:GetObjectVersion", "s3:PutObject", "s3:DeleteObject", "s3:AbortMultipartUpload", "s3:ListMultipartUploadParts"]
                      Resource:
                        - Fn::Sub: "${RetentionBucket.Arn}/slab/*"
                        - Fn::Sub: "${RetentionBucket.Arn}/safeguards-data/slab/*"
                        - Fn::Sub: "${RetentionBucket.Arn}/media/*"
                        - Fn::Sub: "${RetentionBucket.Arn}/safeguards-data/media/*"
                        - Fn::Sub: "${RetentionBucket.Arn}/slab-manifest/*"
                        - Fn::Sub: "${RetentionBucket.Arn}/safeguards-data/slab-manifest/*"
                    - Sid: ReadInventoryReports
                      Effect: Allow
                      Action: s3:GetObject
                      Resource:
                        - Fn::Sub: "${RetentionBucket.Arn}/inventory/*"
                        - Fn::Sub: "${RetentionBucket.Arn}/safeguards-data/inventory/*"
                    - Sid: ListRetentionPrefixes
                      Effect: Allow
                      Action: s3:ListBucket
                      Resource: {"Fn::Sub": "${RetentionBucket.Arn}"}
                      Condition:
                        StringLike:
                          s3:prefix: ["slab/*", "safeguards-data/slab/*", "media/*", "safeguards-data/media/*", "slab-manifest/*", "safeguards-data/slab-manifest/*", "inventory/*", "safeguards-data/inventory/*"]
                    - Sid: ReadBucketConfiguration
                      Effect: Allow
                      Action: ["s3:GetBucketLocation", "s3:GetBucketVersioning", "s3:GetLifecycleConfiguration", "s3:GetEncryptionConfiguration", "s3:GetBucketPublicAccessBlock", "s3:GetBucketOwnershipControls", "s3:GetBucketObjectLockConfiguration", "s3:GetBucketRequestPayment", "s3:GetReplicationConfiguration", "s3:GetMetricsConfiguration", "s3:GetInventoryConfiguration", "s3:GetBucketPolicy"]
                      Resource: {"Fn::Sub": "${RetentionBucket.Arn}"}
                    - Sid: ListUnfinishedMultipartUploads
                      Effect: Allow
                      Action: s3:ListBucketMultipartUploads
                      Resource: {"Fn::Sub": "${RetentionBucket.Arn}"}
                    - Sid: EncryptAndDecryptThroughS3
                      Effect: Allow
                      Action: ["kms:GenerateDataKey", "kms:Decrypt"]
                      Resource: {"Fn::GetAtt": [RetentionKey, Arn]}
                      Condition:
                        StringEquals:
                          kms:ViaService: {"Fn::Sub": "s3.${AWS::Region}.${AWS::URLSuffix}"}

        # The role for erasing media.
        MediaErasureRole:
          Type: AWS::IAM::Role
          Properties:
            RoleName:
              Fn::Sub: "anthropic-efs-${RoleDigest}-media-erasure"
            Description: Anthropic's media purge lists media/ and permanently deletes object versions under it through this role, and nothing else.
            AssumeRolePolicyDocument:
              Version: "2012-10-17"
              Statement:
                - Sid: AnthropicRolesAssumeWithExternalIdAndPurpose
                  Effect: Allow
                  Principal: {"AWS": "arn:aws:iam::804820989669:root"}
                  Action: sts:AssumeRole
                  Condition:
                    StringEquals:
                      aws:PrincipalOrgID: o-xxxxxxxxxx
                      sts:ExternalId: {"Fn::If": [HasUserProfileId, {"Fn::Sub": "anthropic-efs:${OrganizationId}:${UserProfileId}"}, {"Fn::Sub": "anthropic-efs:${OrganizationId}"}]}
                      sts:SourceIdentity: [anthropic-efs-purge]
                    ArnLike: {"aws:PrincipalArn": "arn:aws:iam::804820989669:role/anthropic-storage-broker-*"}
                - Sid: AnthropicRolesNameTheirPurpose
                  Effect: Allow
                  Principal: {"AWS": "arn:aws:iam::804820989669:root"}
                  Action: sts:SetSourceIdentity
                  Condition:
                    StringEquals:
                      aws:PrincipalOrgID: o-xxxxxxxxxx
                      sts:SourceIdentity: [anthropic-efs-purge]
                    ArnLike: {"aws:PrincipalArn": "arn:aws:iam::804820989669:role/anthropic-storage-broker-*"}
            Policies:
              - PolicyName: anthropic-media-erasure
                PolicyDocument:
                  Version: "2012-10-17"
                  Statement:
                    - Sid: ListMediaVersions
                      Effect: Allow
                      Action: s3:ListBucketVersions
                      Resource: {"Fn::Sub": "${RetentionBucket.Arn}"}
                      Condition:
                        StringLike:
                          s3:prefix: ["media/*", "safeguards-data/media/*"]
                    - Sid: HardDeleteMediaVersions
                      Effect: Allow
                      Action: s3:DeleteObjectVersion
                      Resource:
                        - Fn::Sub: "${RetentionBucket.Arn}/media/*"
                        - Fn::Sub: "${RetentionBucket.Arn}/safeguards-data/media/*"

        # The role for "Test setup" and later checks.
        VerifyRole:
          Type: AWS::IAM::Role
          Properties:
            RoleName:
              Fn::Sub: "anthropic-efs-${RoleDigest}-verify"
            Description: Anthropic's verifier writes, reads and deletes test objects under verify/ through this role, reads the bucket configuration, and may read the inventory report manifests under inventory/.
            AssumeRolePolicyDocument:
              Version: "2012-10-17"
              Statement:
                - Sid: AnthropicRolesAssumeWithExternalIdAndPurpose
                  Effect: Allow
                  Principal: {"AWS": "arn:aws:iam::804820989669:root"}
                  Action: sts:AssumeRole
                  Condition:
                    StringEquals:
                      aws:PrincipalOrgID: o-xxxxxxxxxx
                      sts:ExternalId: {"Fn::If": [HasUserProfileId, {"Fn::Sub": "anthropic-efs:${OrganizationId}:${UserProfileId}"}, {"Fn::Sub": "anthropic-efs:${OrganizationId}"}]}
                      sts:SourceIdentity: [anthropic-efs-verify]
                    ArnLike: {"aws:PrincipalArn": "arn:aws:iam::804820989669:role/anthropic-storage-broker-*"}
                - Sid: AnthropicRolesNameTheirPurpose
                  Effect: Allow
                  Principal: {"AWS": "arn:aws:iam::804820989669:root"}
                  Action: sts:SetSourceIdentity
                  Condition:
                    StringEquals:
                      aws:PrincipalOrgID: o-xxxxxxxxxx
                      sts:SourceIdentity: [anthropic-efs-verify]
                    ArnLike: {"aws:PrincipalArn": "arn:aws:iam::804820989669:role/anthropic-storage-broker-*"}
            Policies:
              - PolicyName: anthropic-verify
                PolicyDocument:
                  Version: "2012-10-17"
                  Statement:
                    - Sid: ProbeUnderVerifyPrefix
                      Effect: Allow
                      Action: ["s3:PutObject", "s3:GetObject", "s3:GetObjectVersion", "s3:DeleteObject", "s3:DeleteObjectVersion"]
                      Resource:
                        - Fn::Sub: "${RetentionBucket.Arn}/verify/*"
                        - Fn::Sub: "${RetentionBucket.Arn}/safeguards-data/verify/*"
                    - Sid: ListVerifyVersions
                      Effect: Allow
                      Action: s3:ListBucketVersions
                      Resource: {"Fn::Sub": "${RetentionBucket.Arn}"}
                      Condition:
                        StringLike:
                          s3:prefix: ["verify/*", "safeguards-data/verify/*"]
                    - Sid: ReadInventoryManifests
                      Effect: Allow
                      Action: s3:GetObject
                      Resource:
                        - Fn::Sub: "${RetentionBucket.Arn}/inventory/*/manifest.json"
                        - Fn::Sub: "${RetentionBucket.Arn}/safeguards-data/inventory/*/manifest.json"
                        - Fn::Sub: "${RetentionBucket.Arn}/inventory/*/manifest.checksum"
                        - Fn::Sub: "${RetentionBucket.Arn}/safeguards-data/inventory/*/manifest.checksum"
                    - Sid: ListInventoryReports
                      Effect: Allow
                      Action: s3:ListBucket
                      Resource: {"Fn::Sub": "${RetentionBucket.Arn}"}
                      Condition:
                        StringLike:
                          s3:prefix: ["inventory/*", "safeguards-data/inventory/*"]
                    - Sid: ReadBucketConfiguration
                      Effect: Allow
                      Action: ["s3:GetBucketLocation", "s3:GetBucketVersioning", "s3:GetLifecycleConfiguration", "s3:GetEncryptionConfiguration", "s3:GetBucketPublicAccessBlock", "s3:GetBucketOwnershipControls", "s3:GetBucketObjectLockConfiguration", "s3:GetBucketRequestPayment", "s3:GetReplicationConfiguration", "s3:GetMetricsConfiguration", "s3:GetInventoryConfiguration", "s3:GetBucketPolicy"]
                      Resource: {"Fn::Sub": "${RetentionBucket.Arn}"}
                    - Sid: ReadBucketTags
                      Effect: Allow
                      Action: s3:GetBucketTagging
                      Resource: {"Fn::Sub": "${RetentionBucket.Arn}"}
                    - Sid: ReadIntelligentTieringConfiguration
                      Effect: Allow
                      Action: s3:GetIntelligentTieringConfiguration
                      Resource: {"Fn::Sub": "${RetentionBucket.Arn}"}
                    - Sid: EncryptAndDecryptThroughS3
                      Effect: Allow
                      Action: ["kms:GenerateDataKey", "kms:Decrypt"]
                      Resource: {"Fn::GetAtt": [RetentionKey, Arn]}
                      Condition:
                        StringEquals:
                          kms:ViaService: {"Fn::Sub": "s3.${AWS::Region}.${AWS::URLSuffix}"}
                    - Sid: DescribeBucketKey
                      Effect: Allow
                      Action: kms:DescribeKey
                      Resource: {"Fn::GetAtt": [RetentionKey, Arn]}

        # The role for transcripts.
        TranscriptsRole:
          Type: AWS::IAM::Role
          Properties:
            RoleName:
              Fn::Sub: "anthropic-efs-${RoleDigest}-transcripts"
            Description: Anthropic writes transcripts under transcripts/ through this role, and lists and permanently deletes them there; it cannot read one.
            AssumeRolePolicyDocument:
              Version: "2012-10-17"
              Statement:
                - Sid: AnthropicRolesAssumeWithExternalIdAndPurpose
                  Effect: Allow
                  Principal: {"AWS": "arn:aws:iam::804820989669:root"}
                  Action: sts:AssumeRole
                  Condition:
                    StringEquals:
                      aws:PrincipalOrgID: o-xxxxxxxxxx
                      sts:ExternalId: {"Fn::If": [HasUserProfileId, {"Fn::Sub": "anthropic-efs:${OrganizationId}:${UserProfileId}"}, {"Fn::Sub": "anthropic-efs:${OrganizationId}"}]}
                      sts:SourceIdentity: [anthropic-efs-transcripts, anthropic-efs-transcripts-removal, anthropic-efs-transcripts-check]
                    ArnLike: {"aws:PrincipalArn": "arn:aws:iam::804820989669:role/anthropic-storage-broker-*"}
                    ArnNotLike: {"aws:PrincipalArn": "arn:aws:iam::804820989669:role/*/*"}
                - Sid: AnthropicRolesNameTheirPurpose
                  Effect: Allow
                  Principal: {"AWS": "arn:aws:iam::804820989669:root"}
                  Action: sts:SetSourceIdentity
                  Condition:
                    StringEquals:
                      aws:PrincipalOrgID: o-xxxxxxxxxx
                      sts:SourceIdentity: [anthropic-efs-transcripts, anthropic-efs-transcripts-removal, anthropic-efs-transcripts-check]
                    ArnLike: {"aws:PrincipalArn": "arn:aws:iam::804820989669:role/anthropic-storage-broker-*"}
                    ArnNotLike: {"aws:PrincipalArn": "arn:aws:iam::804820989669:role/*/*"}
                - Sid: OnlyNamedRolesMayRemove
                  Effect: Deny
                  Principal: {"AWS": "*"}
                  Action: sts:AssumeRole
                  Condition:
                    ArnNotEquals:
                      aws:PrincipalArn: ["arn:aws:iam::804820989669:role/anthropic-storage-broker-transcripts"]
                    StringEquals:
                      sts:SourceIdentity: anthropic-efs-transcripts-removal

        TranscriptsRolePolicy:
          Type: AWS::IAM::RolePolicy
          Properties:
            RoleName:
              Ref: TranscriptsRole
            PolicyName:
              Fn::Sub: "anthropic-efs-transcripts-${BucketName}"
            PolicyDocument:
              Version: "2012-10-17"
              Statement:
                # A write must ask for SSE-KMS and name this stack's key by its full
                # ARN, so every transcript is encrypted under that key, and must carry
                # If-None-Match, so S3 refuses a write onto a name that is taken.
                - Sid: TranscriptsWritesNamingTheKey
                  Effect: Allow
                  Action: s3:PutObject
                  Resource: {"Fn::Sub": "${RetentionBucket.Arn}/transcripts/*"}
                  Condition:
                    StringEquals:
                      aws:SourceIdentity: anthropic-efs-transcripts
                      s3:x-amz-server-side-encryption: aws:kms
                      s3:x-amz-server-side-encryption-aws-kms-key-id: {"Fn::GetAtt": [RetentionKey, Arn]}
                    "Null":
                      s3:if-none-match: "false"
                - Sid: TranscriptsRemovalListsVersions
                  Effect: Allow
                  Action: s3:ListBucketVersions
                  Resource: {"Fn::Sub": "${RetentionBucket.Arn}"}
                  Condition:
                    StringEquals:
                      aws:SourceIdentity: anthropic-efs-transcripts-removal
                    StringLike:
                      s3:prefix: "transcripts/*"
                - Sid: TranscriptsRemovalDeletesVersions
                  Effect: Allow
                  Action: s3:DeleteObjectVersion
                  Resource: {"Fn::Sub": "${RetentionBucket.Arn}/transcripts/*"}
                  Condition:
                    StringEquals:
                      aws:SourceIdentity: anthropic-efs-transcripts-removal
                - Sid: SetupCheckWritesItsProbe
                  Effect: Allow
                  Action: s3:PutObject
                  Resource: {"Fn::Sub": "${RetentionBucket.Arn}/transcripts/test-setup/*"}
                  Condition:
                    StringEquals:
                      aws:SourceIdentity: anthropic-efs-transcripts-check
                      s3:x-amz-server-side-encryption: aws:kms
                      s3:x-amz-server-side-encryption-aws-kms-key-id: {"Fn::GetAtt": [RetentionKey, Arn]}
                    "Null":
                      s3:if-none-match: "false"
                - Sid: SetupCheckListsItsProbe
                  Effect: Allow
                  Action: s3:ListBucketVersions
                  Resource: {"Fn::Sub": "${RetentionBucket.Arn}"}
                  Condition:
                    StringEquals:
                      aws:SourceIdentity: anthropic-efs-transcripts-check
                    StringLike:
                      s3:prefix: "transcripts/test-setup/*"
                - Sid: SetupCheckRemovesItsProbe
                  Effect: Allow
                  Action: ["s3:DeleteObject", "s3:DeleteObjectVersion"]
                  Resource: {"Fn::Sub": "${RetentionBucket.Arn}/transcripts/test-setup/*"}
                  Condition:
                    StringEquals:
                      aws:SourceIdentity: anthropic-efs-transcripts-check
                - Sid: EncryptAndDecryptThroughS3
                  Effect: Allow
                  Action: ["kms:GenerateDataKey", "kms:Decrypt"]
                  Resource: {"Fn::GetAtt": [RetentionKey, Arn]}
                  Condition:
                    StringEquals:
                      kms:ViaService: {"Fn::Sub": "s3.${AWS::Region}.${AWS::URLSuffix}"}

        # One role writes cases and reads your responses. Anthropic names each
        # session's job in its source identity, which CloudTrail records. Only the
        # identity anthropic-efs-review-removal can delete, and its only S3 actions
        # are to list versions and delete. The identities anthropic-efs-review-cases
        # and anthropic-efs-review-responses each hold all the role's other grants.
        ReviewRole:
          Type: AWS::IAM::Role
          Properties:
            RoleName:
              Fn::Sub: "anthropic-efs-${RoleDigest}-review"
            Description: Anthropic writes, reads and lists review cases, writes summaries and notices, and reads and lists your responses through this role. A session with source identity anthropic-efs-review-removal can only list and permanently delete review cases, summaries and notices. This role cannot read a transcript, or write, change or delete your responses.
            AssumeRolePolicyDocument:
              Version: "2012-10-17"
              Statement:
                - Sid: AnthropicRolesAssumeWithExternalIdAndPurpose
                  Effect: Allow
                  Principal: {"AWS": "arn:aws:iam::804820989669:root"}
                  Action: sts:AssumeRole
                  Condition:
                    StringEquals:
                      aws:PrincipalOrgID: o-xxxxxxxxxx
                      sts:ExternalId: {"Fn::If": [HasUserProfileId, {"Fn::Sub": "anthropic-efs:${OrganizationId}:${UserProfileId}"}, {"Fn::Sub": "anthropic-efs:${OrganizationId}"}]}
                      sts:SourceIdentity: [anthropic-efs-review-cases, anthropic-efs-review-responses, anthropic-efs-review-removal]
                    ArnLike: {"aws:PrincipalArn": "arn:aws:iam::804820989669:role/anthropic-review-broker-*"}
                    ArnNotLike: {"aws:PrincipalArn": "arn:aws:iam::804820989669:role/*/*"}
                - Sid: AnthropicRolesNameTheirPurpose
                  Effect: Allow
                  Principal: {"AWS": "arn:aws:iam::804820989669:root"}
                  Action: sts:SetSourceIdentity
                  Condition:
                    StringEquals:
                      aws:PrincipalOrgID: o-xxxxxxxxxx
                      sts:SourceIdentity: [anthropic-efs-review-cases, anthropic-efs-review-responses, anthropic-efs-review-removal]
                    ArnLike: {"aws:PrincipalArn": "arn:aws:iam::804820989669:role/anthropic-review-broker-*"}
                    ArnNotLike: {"aws:PrincipalArn": "arn:aws:iam::804820989669:role/*/*"}
                - Sid: OnlyNamedRolesMayRemove
                  Effect: Deny
                  Principal: {"AWS": "*"}
                  Action: sts:AssumeRole
                  Condition:
                    ArnNotEquals:
                      aws:PrincipalArn: ["arn:aws:iam::804820989669:role/anthropic-review-broker-cases", "arn:aws:iam::804820989669:role/anthropic-review-broker-aws"]
                    StringEquals:
                      sts:SourceIdentity: anthropic-efs-review-removal

        ReviewRolePolicy:
          Type: AWS::IAM::RolePolicy
          Properties:
            RoleName:
              Ref: ReviewRole
            PolicyName:
              Fn::Sub: "anthropic-efs-review-${BucketName}"
            PolicyDocument:
              Version: "2012-10-17"
              Statement:
                - Sid: ReviewWritesCasesNamingTheKey
                  Effect: Allow
                  Action: s3:PutObject
                  Resource: {"Fn::Sub": "${RetentionBucket.Arn}/review-cases/*"}
                  Condition:
                    StringEquals:
                      s3:x-amz-server-side-encryption: aws:kms
                      s3:x-amz-server-side-encryption-aws-kms-key-id: {"Fn::GetAtt": [RetentionKey, Arn]}
                    StringNotEquals:
                      aws:SourceIdentity: anthropic-efs-review-removal
                - Sid: ReviewReadsCasesAndResponses
                  Effect: Allow
                  Action: s3:GetObject
                  Resource:
                    - Fn::Sub: "${RetentionBucket.Arn}/review-cases/*"
                    - Fn::Sub: "${RetentionBucket.Arn}/review-responses/*"
                  Condition:
                    StringNotEquals:
                      aws:SourceIdentity: anthropic-efs-review-removal
                - Sid: ReviewListsCasesAndResponses
                  Effect: Allow
                  Action: s3:ListBucket
                  Resource: {"Fn::Sub": "${RetentionBucket.Arn}"}
                  Condition:
                    StringLike:
                      s3:prefix: ["review-cases/*", "review-responses/*"]
                    StringNotEquals:
                      aws:SourceIdentity: anthropic-efs-review-removal
                - Sid: ReviewCreatesSummariesAndNotices
                  Effect: Allow
                  Action: s3:PutObject
                  Resource:
                    - Fn::Sub: "${RetentionBucket.Arn}/review-summaries/*"
                    - Fn::Sub: "${RetentionBucket.Arn}/review-notices/*"
                  Condition:
                    StringEquals:
                      s3:x-amz-server-side-encryption: aws:kms
                      s3:x-amz-server-side-encryption-aws-kms-key-id: {"Fn::GetAtt": [RetentionKey, Arn]}
                    "Null":
                      s3:if-none-match: "false"
                    StringNotEquals:
                      aws:SourceIdentity: anthropic-efs-review-removal
                - Sid: ReviewRemovalListsVersions
                  Effect: Allow
                  Action: s3:ListBucketVersions
                  Resource: {"Fn::Sub": "${RetentionBucket.Arn}"}
                  Condition:
                    StringEquals:
                      aws:SourceIdentity: anthropic-efs-review-removal
                    StringLike:
                      s3:prefix: ["review-cases/*", "review-summaries/*", "review-notices/*"]
                - Sid: ReviewRemovalDeletesVersions
                  Effect: Allow
                  Action: s3:DeleteObjectVersion
                  Resource:
                    - Fn::Sub: "${RetentionBucket.Arn}/review-cases/*"
                    - Fn::Sub: "${RetentionBucket.Arn}/review-summaries/*"
                    - Fn::Sub: "${RetentionBucket.Arn}/review-notices/*"
                  Condition:
                    StringEquals:
                      aws:SourceIdentity: anthropic-efs-review-removal
                - Sid: EncryptAndDecryptThroughS3
                  Effect: Allow
                  Action: ["kms:GenerateDataKey", "kms:Decrypt"]
                  Resource: {"Fn::GetAtt": [RetentionKey, Arn]}
                  Condition:
                    StringEquals:
                      kms:ViaService: {"Fn::Sub": "s3.${AWS::Region}.${AWS::URLSuffix}"}

        StackNameCheck:
          Type: AWS::CloudFormation::WaitConditionHandle
          Metadata:
            Check: {"Fn::Select": [1, {"Fn::If": [NamedAfterDigest, [a, b], [a]]}]}

      Outputs:
        BucketName:
          Description: The bucket.
          Value:
            Ref: RetentionBucket
        BucketRegion:
          Description: The region of the bucket and key.
          Value:
            Ref: AWS::Region
        KeyArn:
          Description: The KMS key that encrypts the bucket.
          Value:
            Fn::GetAtt: [RetentionKey, Arn]
        IngestRoleArn:
          Description: The ingest role.
          Value:
            Fn::GetAtt: [IngestRole, Arn]
        ReadRoleArn:
          Description: The read role.
          Value:
            Fn::GetAtt: [ReadRole, Arn]
        MaintenanceRoleArn:
          Description: The maintenance role.
          Value:
            Fn::GetAtt: [MaintenanceRole, Arn]
        MediaErasureRoleArn:
          Description: The media-erasure role.
          Value:
            Fn::GetAtt: [MediaErasureRole, Arn]
        VerifyRoleArn:
          Description: The verifier role.
          Value:
            Fn::GetAtt: [VerifyRole, Arn]
        TemplateVersion:
          Description: The version of this file.
          Value: "2"
        TranscriptsRoleArn:
          Description: The transcripts role.
          Value:
            Fn::GetAtt: [TranscriptsRole, Arn]
        ReviewRoleArn:
          Description: The review role.
          Value:
            Fn::GetAtt: [ReviewRole, Arn]
      ```
    </File>
  </Tab>

  <Tab title="Terraform file">
    <File filename="customer-bucket-setup.tf">
      ```hcl
      # A copy for reading, from Anthropic's documentation. Don't deploy it: o-xxxxxxxxxx stands in for Anthropic's AWS organization ID. Use the file that the Claude Console gives you.
      # Anthropic storage setup (Terraform): one bucket for retained data, transcripts
      # and review files.
      # Documentation:
      # https://platform.claude.com/docs/en/manage-claude/enterprise-frontier-safeguards/external-storage
      #
      # The commands below are for bash or zsh. In PowerShell, first run
      # $env:AWS_REGION = "us-east-1", with your region in place of us-east-1, leave
      # AWS_REGION=... off each terraform command, and make each backslash a backtick.
      #
      # Apply it with Terraform 1.5 or later and AWS provider 5.x or 6.x, with
      # credentials for the AWS account that will own the bucket, from a directory
      # that holds only this file, one directory for each bucket. Apply the file as it
      # is. The bucket and key are created in the region that AWS_REGION sets. This
      # command sets us-east-1, which Anthropic recommends; if the Console's command
      # names another region, use that one:
      #   terraform init
      #   AWS_REGION=us-east-1 terraform apply -var "bucket_name=<bucket name>" \
      #     -var "organization_id=<organization id>" -var "region=us-east-1"
      # Apply it in the AWS region shown in the Console's command. A bucket in any
      # region but the one entered in the Console fails "Test setup". The apply stops
      # without creating anything if your region is in AWS GovCloud (US), China or
      # another separate part of AWS, or if the bucket name is already taken, in your
      # AWS account or anyone else's.
      # Read every plan before you apply it.
      # When the apply finishes, press "Test setup" in the Console.
      #
      # If another company gave you the organization id, add
      # -var "user_profile_id=<your user profile ID, which that company has>" every
      # time, unless your copy has that value written in. A later apply with neither
      # stops before it changes anything.
      # Before you apply, give that company your AWS account's ID, the bucket's name
      # and the AWS region. Afterwards, tell it that you have applied: it, not you,
      # presses "Test setup". Where this file speaks of the Console or sends you to
      # Anthropic, turn to that company.
      # If you apply this for one of your own customers, pass that customer's
      # user_profile_id in the same way.
      #
      # "Test setup", and later checks, read the bucket's configuration, try the
      # roles (some tries are meant to be refused), and write, read and delete one
      # small test object under verify/ or safeguards-data/verify/.
      # The check for transcripts writes and deletes one under transcripts/test-setup/.
      #
      # transcripts_expiry_days and review_expiry_days have defaults. To set the
      # second, see its description and add -var "review_expiry_days=<days>".
      # When you apply again, use the same region and the same values. Only
      # review_expiry_days may change, and transcripts_expiry_days if Anthropic gives
      # you another number. The role names hold 20 characters made from
      # organization_id, user_profile_id and bucket_name. If either id changes, the
      # apply stops and says why. Forcing the change replaces the roles: once "Test
      # setup" has passed, Anthropic can then no longer reach your bucket.
      # Do not apply this file in a directory where you applied an older file. If the
      # role names in your Terraform outputs lack those 20 characters, as
      # anthropic-efs-ingest does, the apply would delete those roles and cut off
      # Anthropic's access to that bucket. Leave those roles as they are and contact
      # Anthropic.
      # Do not edit the bucket configuration, the bucket policy, the key's policy, the
      # roles or their policies after applying, except to set review_expiry_days.
      #
      # To let your own users read transcripts and review files, allow them, in their
      # own IAM policies, s3:GetObject under transcripts/ and the review folders,
      # s3:ListBucket limited to those folders by an s3:prefix condition, and
      # kms:Decrypt on the key. The key also encrypts the files of retained data, so
      # give them no S3 grant on other folders. Nothing this file creates needs to
      # change for that. To read a file's earlier versions, they also need
      # s3:GetObjectVersion and s3:ListBucketVersions, with the same limits. To write
      # responses, they also need s3:PutObject on review-responses/* and
      # kms:GenerateDataKey and kms:Decrypt on the key. Write responses under
      # review-responses/ with the bucket's default encryption: Anthropic cannot read
      # one under another KMS key.
      #
      # Anyone in this AWS account who can create IAM roles, or has wide S3 and KMS
      # rights, can read transcripts, review files and file metadata, delete files and
      # cut off Anthropic's access. Weigh that before you share the account.
      #
      # To record each delete that a role makes, turn on CloudTrail data events for
      # this bucket: an event names the role and its source identity. Lifecycle
      # expiry is not in those events.
      #
      # The bucket policy refuses every IAM role whose name starts with
      # anthropic-efs-, except roles in this AWS account with no path whose names
      # start with anthropic-efs-, those 20 characters and a hyphen. If a role of
      # yours needs the bucket, such as the role that runs Terraform, keep
      # anthropic-efs- out of its name and path.
      #
      # The key, the bucket, its settings and its policy are marked
      # prevent_destroy: Terraform refuses any plan that deletes or replaces them,
      # terraform destroy included, as long as their blocks are in this file. If
      # you delete one of those blocks, the next apply destroys what it describes.
      # To stop managing them with Terraform but keep them, first run terraform
      # state rm on each of them.
      #
      # To end Anthropic's access to this bucket, first read "Stop using your bucket"
      # in the documentation, then remove only the seven roles and their policies.
      # The bucket, its lifecycle rules and the key stay, so transcripts and review
      # files still expire. Retained data stays until you delete it. Use the same
      # values and the region you applied in (change us-east-1 here if you applied
      # elsewhere):
      #   AWS_REGION=us-east-1 terraform destroy "-target=aws_iam_role.anthropic" \
      #     "-target=aws_iam_role.transcripts_and_review" \
      #     -var "bucket_name=<bucket name>" -var "organization_id=<organization id>" \
      #     -var "region=us-east-1"
      # If you applied with user_profile_id, pass it here too.
      # Terraform's warnings about -target are expected here.
      # A later terraform apply with the same values creates them again.
      #
      # The role descriptions below name the folders at the top of the bucket; each
      # grant and rule for retained data holds under safeguards-data/ too.
      # Transcripts are under transcripts/. Review files are under review-cases/,
      # review-responses/, review-summaries/ and review-notices/.
      #
      # Every setup has all seven roles, used or not, so that a later choice of what
      # to keep in this bucket needs no update to the setup.

      terraform {
        required_version = ">= 1.5.0"
        required_providers {
          aws = {
            source = "hashicorp/aws"

            # Test any provider version outside this range first.
            version = ">= 5.0, <= 6.75.0"
          }
        }
      }

      variable "bucket_name" {
        type        = string
        description = "The name of the bucket this file creates in your account. If you entered a name in the Claude Console, use that one. If another company registers the bucket for you, use the name that you gave that company."
        validation {
          condition     = can(regex("^[a-z0-9][a-z0-9-]{1,61}[a-z0-9]$", var.bucket_name))
          error_message = "bucket_name must be an S3 bucket name of 3 to 63 lower-case letters, digits and hyphens, starting and ending with a letter or digit."
        }
      }

      variable "organization_id" {
        type        = string
        description = "The Anthropic organization id, not your AWS Organizations id, copied exactly from the Claude Console or as you were given it. If it differs, Anthropic cannot use the roles."
        validation {
          condition     = can(regex("^[a-z0-9]([a-z0-9._-]{0,126}[a-z0-9])?$", var.organization_id))
          error_message = "organization_id must be 1 to 128 lower-case letters, digits, \".\", \"_\" and \"-\", starting and ending with a letter or digit."
        }
      }

      variable "region" {
        type        = string
        description = "The AWS region of the bucket, as the Console's command gives it. The apply stops if AWS_REGION or your AWS profile sets another region."
        validation {
          condition     = can(regex("^[a-z]{2}(-[a-z]+)+-[0-9]+$", var.region))
          error_message = "region must be the name of an AWS region, such as us-east-1."
        }
      }

      variable "user_profile_id" {
        type        = string
        default     = ""
        description = "Leave this empty unless the bucket is for one customer of a company that offers Claude to its own customers. For such a bucket, pass that customer's user profile ID, which starts with \"uprof_\" and which that company has, every time you apply, and do not apply without it. With a value, the roles accept only the calls that Anthropic makes for that customer. Left empty, they accept the calls that it makes for the whole organization that organization_id names, which can include that company's other customers. That company registers the bucket and tests the setup: before the apply it needs the AWS account's ID, the bucket's name and the AWS region, and afterwards it needs to be told that the apply is done."
        validation {
          condition     = can(regex("^(uprof_[A-Za-z0-9_]{1,58})?$", var.user_profile_id))
          error_message = "user_profile_id must be empty, or \"uprof_\" followed by 1 to 58 letters, digits and \"_\"."
        }
      }

      variable "transcripts_expiry_days" {
        type        = number
        default     = 28
        description = "The number of days after which a transcript expires. A review summary expires after the same number of days, or after review_expiry_days if that is shorter. Keep the default unless Anthropic gives you another number. An expired file becomes a noncurrent version, which expires 3 days later."
        validation {
          condition     = var.transcripts_expiry_days >= 1 && var.transcripts_expiry_days <= 28 && floor(var.transcripts_expiry_days) == var.transcripts_expiry_days
          error_message = "transcripts_expiry_days must be a whole number of days from 1 to 28."
        }
      }

      variable "review_expiry_days" {
        type        = number
        default     = 2555
        description = "The number of days after which a review file expires, counted from the time it is written or replaced. Review files are cases, summaries, notices and your own responses. The default is about 7 years. You can set another number, up to 9999. Set it at least 8 days longer than the time to respond to a case (ask Anthropic for it): a file expires even if its review is not complete. A new number also applies to the files already in the bucket, so a lower number can expire older files and remove earlier versions. Every object whose name starts with review- expires; a summary expires after transcripts_expiry_days if that is shorter. An expired, replaced or deleted file stays as a noncurrent version for the same number of days again (at most 3 for a summary), so you can read a case's earlier versions. To remove a file at once, delete all its versions."
        validation {
          condition     = var.review_expiry_days >= 1 && var.review_expiry_days <= 9999 && floor(var.review_expiry_days) == var.review_expiry_days
          error_message = "review_expiry_days must be a whole number of days from 1 to 9999."
        }
      }

      data "aws_caller_identity" "current" {}
      data "aws_partition" "current" {}
      data "aws_region" "current" {}

      locals {
        anthropic_account_id          = "804820989669"
        anthropic_aws_organization_id = "o-xxxxxxxxxx"

        template_version = "2"

        account_id = data.aws_caller_identity.current.account_id
        partition  = data.aws_partition.current.partition

        region     = aws_s3_bucket.retention.region
        url_suffix = data.aws_partition.current.dns_suffix

        provider_region = split(".", data.aws_region.current.endpoint)[1]

        bucket_arn  = "arn:${local.partition}:s3:::${var.bucket_name}"
        external_id = var.user_profile_id == "" ? "anthropic-efs:${var.organization_id}" : "anthropic-efs:${var.organization_id}:${var.user_profile_id}"
        # Makes the role names this bucket's own. Do not change this line.
        role_digest = substr(sha256("${local.external_id}/${var.bucket_name}"), 0, 20)

        anthropic_root  = "arn:aws:iam::${local.anthropic_account_id}:root"
        anthropic_role  = "arn:aws:iam::${local.anthropic_account_id}:role"
        storage_callers = "arn:aws:iam::${local.anthropic_account_id}:role/anthropic-storage-broker-*"
        review_callers  = "arn:aws:iam::${local.anthropic_account_id}:role/anthropic-review-broker-*"

        pathed_roles = "arn:aws:iam::${local.anthropic_account_id}:role/*/*"

        s3_via_service   = "s3.${local.region}.${local.url_suffix}"
        inventory_fields = ["Size", "LastModifiedDate", "ETag", "StorageClass", "IsMultipartUploaded", "EncryptionStatus"]

        roles = {
          "ingest" = {
            description       = "Anthropic writes retained data under slab/ and media/ through this role."
            source_identities = ["anthropic-efs-ingest"]
          }
          "read" = {
            description       = "Anthropic reads under slab/, media/ and slab-manifest/ through this role, and lists those three prefixes."
            source_identities = ["anthropic-efs-read"]
          }
          "maintenance" = {
            description       = "Anthropic's maintenance reads, writes and soft-deletes objects under slab/, media/ and slab-manifest/ through this role, and reads the bucket's inventory reports under inventory/; it never removes an object version."
            source_identities = ["anthropic-efs-maint-manifest", "anthropic-efs-maint-rewrite", "anthropic-efs-maint-reclaim", "anthropic-efs-maint-backstop"]
          }
          "media-erasure" = {
            description       = "Anthropic's media purge lists media/ and permanently deletes object versions under it through this role, and nothing else."
            source_identities = ["anthropic-efs-purge"]
          }
          "verify" = {
            description       = "Anthropic's verifier writes, reads and deletes test objects under verify/ through this role, reads the bucket configuration, and may read the inventory report manifests under inventory/."
            source_identities = ["anthropic-efs-verify"]
          }
        }

        transcripts_and_review_roles = {
          "transcripts" = {
            description       = "Anthropic writes transcripts under transcripts/ through this role, and lists and permanently deletes them there; it cannot read one."
            source_identities = ["anthropic-efs-transcripts", "anthropic-efs-transcripts-removal", "anthropic-efs-transcripts-check"]
            caller_pattern    = local.storage_callers
            removal_identity  = "anthropic-efs-transcripts-removal"
            removal_callers   = ["${local.anthropic_role}/anthropic-storage-broker-transcripts"]
          }
          # One role writes cases and reads your responses. Anthropic names each
          # session's job in its source identity, which CloudTrail records. Only the
          # identity anthropic-efs-review-removal can delete, and its only S3 actions
          # are to list versions and delete. Each of the other two identities holds
          # all the role's other grants.
          "review" = {
            description       = "Anthropic writes, reads and lists review cases, writes summaries and notices, and reads and lists your responses through this role. A session with source identity anthropic-efs-review-removal can only list and permanently delete review cases, summaries and notices. This role cannot read a transcript, or write, change or delete your responses."
            source_identities = ["anthropic-efs-review-cases", "anthropic-efs-review-responses", "anthropic-efs-review-removal"]
            caller_pattern    = local.review_callers
            removal_identity  = "anthropic-efs-review-removal"
            removal_callers   = ["${local.anthropic_role}/anthropic-review-broker-cases", "${local.anthropic_role}/anthropic-review-broker-aws"]
          }
        }

        bucket_configuration_reads = [
          "s3:GetBucketLocation",
          "s3:GetBucketVersioning",
          "s3:GetLifecycleConfiguration",
          "s3:GetEncryptionConfiguration",
          "s3:GetBucketPublicAccessBlock",
          "s3:GetBucketOwnershipControls",
          "s3:GetBucketObjectLockConfiguration",
          "s3:GetBucketRequestPayment",
          "s3:GetReplicationConfiguration",
          "s3:GetMetricsConfiguration",
          "s3:GetInventoryConfiguration",
          "s3:GetBucketPolicy",
        ]
      }

      # The KMS key that encrypts the bucket.
      resource "aws_kms_key" "retention" {
        depends_on = [aws_s3_bucket.retention]

        description              = "Encryption key for the bucket ${var.bucket_name}"
        is_enabled               = true
        enable_key_rotation      = true
        customer_master_key_spec = "SYMMETRIC_DEFAULT"
        key_usage                = "ENCRYPT_DECRYPT"
        deletion_window_in_days  = 30

        policy = jsonencode({
          Version = "2012-10-17"
          Statement = [
            {
              Sid       = "AccountRootAdministersTheKey"
              Effect    = "Allow"
              Principal = { AWS = "arn:${local.partition}:iam::${local.account_id}:root" }
              Action    = "kms:*"
              Resource  = "*"
            },
            {
              Sid       = "S3InventoryEncryptsReportsWithTheKey"
              Effect    = "Allow"
              Principal = { Service = "s3.amazonaws.com" }
              Action    = "kms:GenerateDataKey"
              Resource  = "*"
              Condition = {
                StringEquals = { "aws:SourceAccount" = local.account_id }
                ArnLike      = { "aws:SourceArn" = local.bucket_arn }
              }
            },
          ]
        })

        lifecycle {
          prevent_destroy = true
        }
      }

      # The bucket.
      resource "aws_s3_bucket" "retention" {
        bucket              = var.bucket_name
        force_destroy       = false
        object_lock_enabled = false
        tags                = { "anthropic-efs-template-version" = local.template_version }

        lifecycle {
          prevent_destroy = true

          precondition {
            condition     = data.aws_partition.current.partition == "aws"
            error_message = "Your AWS region is in AWS GovCloud (US), China or another separate part of AWS. This file works only in the standard AWS regions, because the Anthropic AWS account that its IAM roles trust exists only there. Nothing was changed. With credentials for a standard AWS account, run the command again with AWS_REGION set to the region you applied in before or, for a first apply, to the region in the Console's command. If you have no command from the Console, use AWS_REGION=us-east-1, which Anthropic recommends."
          }
          precondition {
            condition     = local.provider_region == var.region
            error_message = "Your AWS provider is set to the region ${local.provider_region}, but the region variable is ${var.region}. Nothing was changed. Set AWS_REGION and the region variable to the region you applied in before or, for a first apply, to the region in the Console's command. If you have no command from the Console, use us-east-1, which Anthropic recommends."
          }
        }
      }

      # The bucket's object ownership.
      resource "aws_s3_bucket_ownership_controls" "retention" {
        bucket = aws_s3_bucket.retention.id
        rule {
          object_ownership = "BucketOwnerEnforced"
        }

        lifecycle {
          prevent_destroy = true
        }
      }

      # The bucket's block on public access.
      resource "aws_s3_bucket_public_access_block" "retention" {
        bucket                  = aws_s3_bucket.retention.id
        block_public_acls       = true
        block_public_policy     = true
        ignore_public_acls      = true
        restrict_public_buckets = true

        depends_on = [aws_s3_bucket_ownership_controls.retention]

        lifecycle {
          prevent_destroy = true
        }
      }

      # The bucket's versioning.
      resource "aws_s3_bucket_versioning" "retention" {
        bucket = aws_s3_bucket.retention.id
        versioning_configuration {
          status = "Enabled"
        }

        depends_on = [aws_s3_bucket_public_access_block.retention]

        lifecycle {
          prevent_destroy = true
        }
      }

      # The bucket's default encryption.
      resource "aws_s3_bucket_server_side_encryption_configuration" "retention" {
        bucket = aws_s3_bucket.retention.id
        rule {
          bucket_key_enabled = true
          apply_server_side_encryption_by_default {
            sse_algorithm     = "aws:kms"
            kms_master_key_id = aws_kms_key.retention.arn
          }
        }

        depends_on = [aws_s3_bucket_versioning.retention]

        lifecycle {
          prevent_destroy = true
        }
      }

      # The bucket's lifecycle rules. Keep them as written: a bucket that lacks one of
      # the required rules, or adds an expiry rule, fails "Test setup" or a later check.
      resource "aws_s3_bucket_lifecycle_configuration" "retention" {
        bucket = aws_s3_bucket.retention.id

        rule {
          id     = "anthropic-slab-noncurrent-expiry"
          status = "Enabled"
          filter {
            prefix = "slab/"
          }
          noncurrent_version_expiration {
            noncurrent_days = 3
          }
        }

        rule {
          id     = "anthropic-media-noncurrent-expiry"
          status = "Enabled"
          filter {
            prefix = "media/"
          }
          noncurrent_version_expiration {
            noncurrent_days = 3
          }
        }

        rule {
          id     = "anthropic-abort-incomplete-multipart"
          status = "Enabled"
          filter {}
          abort_incomplete_multipart_upload {
            days_after_initiation = 7
          }
        }

        rule {
          id     = "anthropic-inventory-report-expiry"
          status = "Enabled"
          filter {
            prefix = "inventory/"
          }
          expiration {
            days = 14
          }
          noncurrent_version_expiration {
            noncurrent_days = 3
          }
        }

        rule {
          id     = "anthropic-safeguards-slab-noncurrent-expiry"
          status = "Enabled"
          filter {
            prefix = "safeguards-data/slab/"
          }
          noncurrent_version_expiration {
            noncurrent_days = 3
          }
        }

        rule {
          id     = "anthropic-safeguards-media-noncurrent-expiry"
          status = "Enabled"
          filter {
            prefix = "safeguards-data/media/"
          }
          noncurrent_version_expiration {
            noncurrent_days = 3
          }
        }

        rule {
          id     = "anthropic-safeguards-inventory-report-expiry"
          status = "Enabled"
          filter {
            prefix = "safeguards-data/inventory/"
          }
          expiration {
            days = 14
          }
          noncurrent_version_expiration {
            noncurrent_days = 3
          }
        }

        rule {
          id     = "anthropic-expire-delete-markers"
          status = "Enabled"
          filter {}
          expiration {
            expired_object_delete_marker = true
          }
        }

        rule {
          id     = "anthropic-efs-transcripts-expiry"
          status = "Enabled"
          filter {
            prefix = "transcripts/"
          }
          expiration {
            days = var.transcripts_expiry_days
          }
          noncurrent_version_expiration {
            noncurrent_days = 3
          }
        }

        rule {
          id     = "anthropic-efs-review-expiry"
          status = "Enabled"
          filter {
            prefix = "review-"
          }
          expiration {
            days = var.review_expiry_days
          }
          noncurrent_version_expiration {
            noncurrent_days = var.review_expiry_days
          }
        }

        rule {
          id     = "anthropic-efs-review-summaries-expiry"
          status = "Enabled"
          filter {
            prefix = "review-summaries/"
          }
          expiration {
            days = var.transcripts_expiry_days
          }
          noncurrent_version_expiration {
            noncurrent_days = 3
          }
        }

        depends_on = [aws_s3_bucket_server_side_encryption_configuration.retention]

        lifecycle {
          prevent_destroy = true
        }
      }

      # S3 Inventory of slab/.
      resource "aws_s3_bucket_inventory" "slab" {
        bucket                   = aws_s3_bucket.retention.id
        name                     = "anthropic-slab"
        enabled                  = true
        included_object_versions = "All"
        optional_fields          = local.inventory_fields
        schedule {
          frequency = "Daily"
        }
        filter {
          prefix = "slab/"
        }
        destination {
          bucket {
            account_id = local.account_id
            bucket_arn = local.bucket_arn
            format     = "Parquet"
            prefix     = "inventory"
          }
        }

        depends_on = [aws_s3_bucket_lifecycle_configuration.retention]

        lifecycle {
          prevent_destroy = true
        }
      }

      # S3 Inventory of media/.
      resource "aws_s3_bucket_inventory" "media" {
        bucket                   = aws_s3_bucket.retention.id
        name                     = "anthropic-media"
        enabled                  = true
        included_object_versions = "All"
        optional_fields          = local.inventory_fields
        schedule {
          frequency = "Daily"
        }
        filter {
          prefix = "media/"
        }
        destination {
          bucket {
            account_id = local.account_id
            bucket_arn = local.bucket_arn
            format     = "Parquet"
            prefix     = "inventory"
          }
        }

        depends_on = [aws_s3_bucket_inventory.slab]

        lifecycle {
          prevent_destroy = true
        }
      }

      # S3 Inventory of safeguards-data/slab/.
      resource "aws_s3_bucket_inventory" "safeguards_slab" {
        bucket                   = aws_s3_bucket.retention.id
        name                     = "anthropic-safeguards-slab"
        enabled                  = true
        included_object_versions = "All"
        optional_fields          = local.inventory_fields
        schedule {
          frequency = "Daily"
        }
        filter {
          prefix = "safeguards-data/slab/"
        }
        destination {
          bucket {
            account_id = local.account_id
            bucket_arn = local.bucket_arn
            format     = "Parquet"
            prefix     = "safeguards-data/inventory"
          }
        }

        depends_on = [aws_s3_bucket_inventory.media]

        lifecycle {
          prevent_destroy = true
        }
      }

      # S3 Inventory of safeguards-data/media/.
      resource "aws_s3_bucket_inventory" "safeguards_media" {
        bucket                   = aws_s3_bucket.retention.id
        name                     = "anthropic-safeguards-media"
        enabled                  = true
        included_object_versions = "All"
        optional_fields          = local.inventory_fields
        schedule {
          frequency = "Daily"
        }
        filter {
          prefix = "safeguards-data/media/"
        }
        destination {
          bucket {
            account_id = local.account_id
            bucket_arn = local.bucket_arn
            format     = "Parquet"
            prefix     = "safeguards-data/inventory"
          }
        }

        depends_on = [aws_s3_bucket_inventory.safeguards_slab]

        lifecycle {
          prevent_destroy = true
        }
      }

      # Creates nothing in AWS. It keeps the first apply's ids in the Terraform state,
      # for the check at the end of the bucket policy.
      resource "terraform_data" "first_external_id" {
        depends_on = [aws_s3_bucket.retention]

        input = local.external_id
        lifecycle {
          ignore_changes = [input]
        }
      }

      # The bucket policy. While NobodyHardDeletesSlabVersions stands, no request can
      # permanently delete a version under slab/ or safeguards-data/slab/; the
      # lifecycle rules still remove versions. To empty the bucket, remove that
      # statement first.
      resource "aws_s3_bucket_policy" "retention" {
        bucket = aws_s3_bucket.retention.id
        policy = jsonencode({
          Version = "2012-10-17"
          Statement = [
            {
              Sid       = "NobodyHardDeletesSlabVersions"
              Effect    = "Deny"
              Principal = "*"
              Action    = "s3:DeleteObjectVersion"
              Resource  = ["${local.bucket_arn}/slab/*", "${local.bucket_arn}/safeguards-data/slab/*"]
            },
            # The next two statements refuse IAM roles named anthropic-efs-*, except roles
            # in this AWS account with no path that fit the pattern under ArnNotLike.
            {
              Sid       = "OnlyThisStacksAnthropicRoles"
              Effect    = "Deny"
              Principal = "*"
              Action    = "s3:*"
              Resource  = [local.bucket_arn, "${local.bucket_arn}/*"]
              Condition = {
                ArnLike    = { "aws:PrincipalArn" = "arn:${local.partition}:iam::*:role/anthropic-efs-*" }
                ArnNotLike = { "aws:PrincipalArn" = "arn:${local.partition}:iam::${local.account_id}:role/anthropic-efs-${local.role_digest}-*" }
              }
            },
            {
              Sid       = "NoAnthropicRoleUnderAPath"
              Effect    = "Deny"
              Principal = "*"
              Action    = "s3:*"
              Resource  = [local.bucket_arn, "${local.bucket_arn}/*"]
              Condition = {
                ArnLike = { "aws:PrincipalArn" = "arn:${local.partition}:iam::*:role/*/anthropic-efs-*" }
              }
            },
            {
              Sid       = "RequireTls"
              Effect    = "Deny"
              Principal = "*"
              Action    = "s3:*"
              Resource  = [local.bucket_arn, "${local.bucket_arn}/*"]
              Condition = {
                Bool = { "aws:SecureTransport" = "false" }
              }
            },
            {
              Sid       = "S3DeliversInventoryReports"
              Effect    = "Allow"
              Principal = { Service = "s3.amazonaws.com" }
              Action    = "s3:PutObject"
              Resource  = ["${local.bucket_arn}/inventory/*", "${local.bucket_arn}/safeguards-data/inventory/*"]
              Condition = {
                StringEquals = {
                  "aws:SourceAccount" = local.account_id
                  "s3:x-amz-acl"      = "bucket-owner-full-control"
                }
                ArnLike = { "aws:SourceArn" = local.bucket_arn }
              }
            },
          ]
        })

        depends_on = [aws_s3_bucket_inventory.safeguards_media]

        lifecycle {
          prevent_destroy = true

          precondition {
            condition     = terraform_data.first_external_id.output == local.external_id
            error_message = "organization_id or user_profile_id is not what this directory keeps from an earlier apply, so this apply would change the names of the roles and cut off Anthropic's access. Nothing was changed. The kept value is ${terraform_data.first_external_id.output} (the organization id follows the first colon, and the user profile ID, if any, follows the second). If that value is right, run the command again with those ids, and leave user_profile_id out if the value has no second colon. To change the value on purpose, pass the new values with -var and add \"-replace=terraform_data.first_external_id\" to the command."
          }
        }
      }

      # The five roles for retained data.
      resource "aws_iam_role" "anthropic" {
        for_each   = local.roles
        depends_on = [aws_s3_bucket_policy.retention]

        name        = "anthropic-efs-${local.role_digest}-${each.key}"
        description = each.value.description
        assume_role_policy = jsonencode({
          Version = "2012-10-17"
          Statement = [
            {
              Sid       = "AnthropicRolesAssumeWithExternalIdAndPurpose"
              Effect    = "Allow"
              Principal = { AWS = local.anthropic_root }
              Action    = "sts:AssumeRole"
              Condition = {
                StringEquals = {
                  "aws:PrincipalOrgID" = local.anthropic_aws_organization_id
                  "sts:ExternalId"     = local.external_id
                  "sts:SourceIdentity" = each.value.source_identities
                }
                ArnLike = {
                  "aws:PrincipalArn" = local.storage_callers
                }
              }
            },
            {
              Sid       = "AnthropicRolesNameTheirPurpose"
              Effect    = "Allow"
              Principal = { AWS = local.anthropic_root }
              Action    = "sts:SetSourceIdentity"
              Condition = {
                StringEquals = {
                  "aws:PrincipalOrgID" = local.anthropic_aws_organization_id
                  "sts:SourceIdentity" = each.value.source_identities
                }
                ArnLike = {
                  "aws:PrincipalArn" = local.storage_callers
                }
              }
            },
          ]
        })
      }

      # The policy of the role for writing.
      resource "aws_iam_role_policy" "ingest" {
        name = "anthropic-ingest"
        role = aws_iam_role.anthropic["ingest"].id
        policy = jsonencode({
          Version = "2012-10-17"
          Statement = [
            {
              Sid      = "WriteSlabAndMedia"
              Effect   = "Allow"
              Action   = ["s3:PutObject", "s3:AbortMultipartUpload", "s3:ListMultipartUploadParts"]
              Resource = ["${local.bucket_arn}/slab/*", "${local.bucket_arn}/safeguards-data/slab/*", "${local.bucket_arn}/media/*", "${local.bucket_arn}/safeguards-data/media/*"]
            },
            {
              Sid       = "EncryptThroughS3"
              Effect    = "Allow"
              Action    = ["kms:GenerateDataKey", "kms:Decrypt"]
              Resource  = aws_kms_key.retention.arn
              Condition = { StringEquals = { "kms:ViaService" = local.s3_via_service } }
            },
          ]
        })
      }

      # The policy of the role for reading.
      resource "aws_iam_role_policy" "read" {
        name = "anthropic-read"
        role = aws_iam_role.anthropic["read"].id
        policy = jsonencode({
          Version = "2012-10-17"
          Statement = [
            {
              Sid    = "ReadRetentionPrefixes"
              Effect = "Allow"
              Action = ["s3:GetObject", "s3:GetObjectVersion"]
              Resource = [
                "${local.bucket_arn}/slab/*",
                "${local.bucket_arn}/safeguards-data/slab/*",
                "${local.bucket_arn}/media/*",
                "${local.bucket_arn}/safeguards-data/media/*",
                "${local.bucket_arn}/slab-manifest/*",
                "${local.bucket_arn}/safeguards-data/slab-manifest/*",
              ]
            },
            {
              Sid       = "ListRetentionPrefixes"
              Effect    = "Allow"
              Action    = ["s3:ListBucket", "s3:ListBucketVersions"]
              Resource  = local.bucket_arn
              Condition = { StringLike = { "s3:prefix" = ["slab/*", "safeguards-data/slab/*", "media/*", "safeguards-data/media/*", "slab-manifest/*", "safeguards-data/slab-manifest/*"] } }
            },
            {
              Sid       = "DecryptThroughS3"
              Effect    = "Allow"
              Action    = ["kms:Decrypt"]
              Resource  = aws_kms_key.retention.arn
              Condition = { StringEquals = { "kms:ViaService" = local.s3_via_service } }
            },
          ]
        })
      }

      # The policy of the role for maintenance.
      resource "aws_iam_role_policy" "maintenance" {
        name = "anthropic-maintenance"
        role = aws_iam_role.anthropic["maintenance"].id
        policy = jsonencode({
          Version = "2012-10-17"
          Statement = [
            {
              Sid    = "ReadWriteSoftDeleteRetentionPrefixes"
              Effect = "Allow"
              Action = [
                "s3:GetObject",
                "s3:GetObjectVersion",
                "s3:PutObject",
                "s3:DeleteObject",
                "s3:AbortMultipartUpload",
                "s3:ListMultipartUploadParts",
              ]
              Resource = [
                "${local.bucket_arn}/slab/*",
                "${local.bucket_arn}/safeguards-data/slab/*",
                "${local.bucket_arn}/media/*",
                "${local.bucket_arn}/safeguards-data/media/*",
                "${local.bucket_arn}/slab-manifest/*",
                "${local.bucket_arn}/safeguards-data/slab-manifest/*",
              ]
            },
            {
              Sid      = "ReadInventoryReports"
              Effect   = "Allow"
              Action   = "s3:GetObject"
              Resource = ["${local.bucket_arn}/inventory/*", "${local.bucket_arn}/safeguards-data/inventory/*"]
            },
            {
              Sid       = "ListRetentionPrefixes"
              Effect    = "Allow"
              Action    = "s3:ListBucket"
              Resource  = local.bucket_arn
              Condition = { StringLike = { "s3:prefix" = ["slab/*", "safeguards-data/slab/*", "media/*", "safeguards-data/media/*", "slab-manifest/*", "safeguards-data/slab-manifest/*", "inventory/*", "safeguards-data/inventory/*"] } }
            },
            {
              Sid      = "ReadBucketConfiguration"
              Effect   = "Allow"
              Action   = local.bucket_configuration_reads
              Resource = local.bucket_arn
            },
            # When this file was written, Anthropic did not make this call. It is
            # granted so that a later use needs no update.
            {
              Sid      = "ListUnfinishedMultipartUploads"
              Effect   = "Allow"
              Action   = "s3:ListBucketMultipartUploads"
              Resource = local.bucket_arn
            },
            {
              Sid       = "EncryptAndDecryptThroughS3"
              Effect    = "Allow"
              Action    = ["kms:GenerateDataKey", "kms:Decrypt"]
              Resource  = aws_kms_key.retention.arn
              Condition = { StringEquals = { "kms:ViaService" = local.s3_via_service } }
            },
          ]
        })
      }

      # The policy of the role for erasing media.
      resource "aws_iam_role_policy" "media_erasure" {
        name = "anthropic-media-erasure"
        role = aws_iam_role.anthropic["media-erasure"].id
        policy = jsonencode({
          Version = "2012-10-17"
          Statement = [
            {
              Sid       = "ListMediaVersions"
              Effect    = "Allow"
              Action    = "s3:ListBucketVersions"
              Resource  = local.bucket_arn
              Condition = { StringLike = { "s3:prefix" = ["media/*", "safeguards-data/media/*"] } }
            },
            {
              Sid      = "HardDeleteMediaVersions"
              Effect   = "Allow"
              Action   = "s3:DeleteObjectVersion"
              Resource = ["${local.bucket_arn}/media/*", "${local.bucket_arn}/safeguards-data/media/*"]
            },
          ]
        })
      }

      # The policy of the role for "Test setup" and later checks.
      resource "aws_iam_role_policy" "verify" {
        name = "anthropic-verify"
        role = aws_iam_role.anthropic["verify"].id
        policy = jsonencode({
          Version = "2012-10-17"
          Statement = [
            {
              Sid    = "ProbeUnderVerifyPrefix"
              Effect = "Allow"
              Action = [
                "s3:PutObject",
                "s3:GetObject",
                "s3:GetObjectVersion",
                "s3:DeleteObject",
                "s3:DeleteObjectVersion",
              ]
              Resource = ["${local.bucket_arn}/verify/*", "${local.bucket_arn}/safeguards-data/verify/*"]
            },
            {
              Sid       = "ListVerifyVersions"
              Effect    = "Allow"
              Action    = "s3:ListBucketVersions"
              Resource  = local.bucket_arn
              Condition = { StringLike = { "s3:prefix" = ["verify/*", "safeguards-data/verify/*"] } }
            },
            # When this file was written, Anthropic did not make this call. It is
            # granted so that a later use needs no update.
            {
              Sid    = "ReadInventoryManifests"
              Effect = "Allow"
              Action = "s3:GetObject"
              Resource = [
                "${local.bucket_arn}/inventory/*/manifest.json",
                "${local.bucket_arn}/safeguards-data/inventory/*/manifest.json",
                "${local.bucket_arn}/inventory/*/manifest.checksum",
                "${local.bucket_arn}/safeguards-data/inventory/*/manifest.checksum",
              ]
            },
            # When this file was written, Anthropic did not make this call. It is
            # granted so that a later use needs no update.
            {
              Sid       = "ListInventoryReports"
              Effect    = "Allow"
              Action    = "s3:ListBucket"
              Resource  = local.bucket_arn
              Condition = { StringLike = { "s3:prefix" = ["inventory/*", "safeguards-data/inventory/*"] } }
            },
            {
              Sid      = "ReadBucketConfiguration"
              Effect   = "Allow"
              Action   = local.bucket_configuration_reads
              Resource = local.bucket_arn
            },
            # When this file was written, Anthropic did not make this call. It is
            # granted so that a later use needs no update.
            {
              Sid      = "ReadBucketTags"
              Effect   = "Allow"
              Action   = "s3:GetBucketTagging"
              Resource = local.bucket_arn
            },
            # When this file was written, Anthropic did not make this call. It is
            # granted so that a later use needs no update.
            {
              Sid      = "ReadIntelligentTieringConfiguration"
              Effect   = "Allow"
              Action   = "s3:GetIntelligentTieringConfiguration"
              Resource = local.bucket_arn
            },
            {
              Sid       = "EncryptAndDecryptThroughS3"
              Effect    = "Allow"
              Action    = ["kms:GenerateDataKey", "kms:Decrypt"]
              Resource  = aws_kms_key.retention.arn
              Condition = { StringEquals = { "kms:ViaService" = local.s3_via_service } }
            },
            # When this file was written, Anthropic did not make this call. It is
            # granted so that a later use needs no update.
            {
              Sid      = "DescribeBucketKey"
              Effect   = "Allow"
              Action   = "kms:DescribeKey"
              Resource = aws_kms_key.retention.arn
            },
          ]
        })
      }

      # The transcripts and review roles. A destroy of the other five removes them too.
      resource "aws_iam_role" "transcripts_and_review" {
        for_each   = local.transcripts_and_review_roles
        depends_on = [aws_s3_bucket_policy.retention, aws_iam_role.anthropic]

        name        = "anthropic-efs-${local.role_digest}-${each.key}"
        description = each.value.description
        assume_role_policy = jsonencode({
          Version = "2012-10-17"
          Statement = [
            {
              Sid       = "AnthropicRolesAssumeWithExternalIdAndPurpose"
              Effect    = "Allow"
              Principal = { AWS = local.anthropic_root }
              Action    = "sts:AssumeRole"
              Condition = {
                StringEquals = {
                  "aws:PrincipalOrgID" = local.anthropic_aws_organization_id
                  "sts:ExternalId"     = local.external_id
                  "sts:SourceIdentity" = each.value.source_identities
                }
                ArnLike = {
                  "aws:PrincipalArn" = each.value.caller_pattern
                }
                ArnNotLike = {
                  "aws:PrincipalArn" = local.pathed_roles
                }
              }
            },
            {
              Sid       = "AnthropicRolesNameTheirPurpose"
              Effect    = "Allow"
              Principal = { AWS = local.anthropic_root }
              Action    = "sts:SetSourceIdentity"
              Condition = {
                StringEquals = {
                  "aws:PrincipalOrgID" = local.anthropic_aws_organization_id
                  "sts:SourceIdentity" = each.value.source_identities
                }
                ArnLike = {
                  "aws:PrincipalArn" = each.value.caller_pattern
                }
                ArnNotLike = {
                  "aws:PrincipalArn" = local.pathed_roles
                }
              }
            },
            {
              Sid       = "OnlyNamedRolesMayRemove"
              Effect    = "Deny"
              Principal = { AWS = "*" }
              Action    = "sts:AssumeRole"
              Condition = {
                ArnNotEquals = {
                  "aws:PrincipalArn" = each.value.removal_callers
                }
                StringEquals = {
                  "sts:SourceIdentity" = each.value.removal_identity
                }
              }
            },
          ]
        })
      }

      # The policy of the role for transcripts. A write must ask for SSE-KMS, name this
      # bucket's key by its full ARN and carry If-None-Match, so S3 refuses a write
      # onto a name that is taken.
      resource "aws_iam_role_policy" "transcripts" {
        name = "anthropic-efs-transcripts-${var.bucket_name}"
        role = aws_iam_role.transcripts_and_review["transcripts"].id
        policy = jsonencode({
          Version = "2012-10-17"
          Statement = [
            {
              Sid      = "TranscriptsWritesNamingTheKey"
              Effect   = "Allow"
              Action   = "s3:PutObject"
              Resource = "${local.bucket_arn}/transcripts/*"
              Condition = {
                StringEquals = {
                  "aws:SourceIdentity"                             = "anthropic-efs-transcripts"
                  "s3:x-amz-server-side-encryption"                = "aws:kms"
                  "s3:x-amz-server-side-encryption-aws-kms-key-id" = aws_kms_key.retention.arn
                }
                Null = { "s3:if-none-match" = "false" }
              }
            },
            {
              Sid      = "TranscriptsRemovalListsVersions"
              Effect   = "Allow"
              Action   = "s3:ListBucketVersions"
              Resource = local.bucket_arn
              Condition = {
                StringEquals = { "aws:SourceIdentity" = "anthropic-efs-transcripts-removal" }
                StringLike   = { "s3:prefix" = "transcripts/*" }
              }
            },
            {
              Sid       = "TranscriptsRemovalDeletesVersions"
              Effect    = "Allow"
              Action    = "s3:DeleteObjectVersion"
              Resource  = "${local.bucket_arn}/transcripts/*"
              Condition = { StringEquals = { "aws:SourceIdentity" = "anthropic-efs-transcripts-removal" } }
            },
            {
              Sid      = "SetupCheckWritesItsProbe"
              Effect   = "Allow"
              Action   = "s3:PutObject"
              Resource = "${local.bucket_arn}/transcripts/test-setup/*"
              Condition = {
                StringEquals = {
                  "aws:SourceIdentity"                             = "anthropic-efs-transcripts-check"
                  "s3:x-amz-server-side-encryption"                = "aws:kms"
                  "s3:x-amz-server-side-encryption-aws-kms-key-id" = aws_kms_key.retention.arn
                }
                Null = { "s3:if-none-match" = "false" }
              }
            },
            {
              Sid      = "SetupCheckListsItsProbe"
              Effect   = "Allow"
              Action   = "s3:ListBucketVersions"
              Resource = local.bucket_arn
              Condition = {
                StringEquals = { "aws:SourceIdentity" = "anthropic-efs-transcripts-check" }
                StringLike   = { "s3:prefix" = "transcripts/test-setup/*" }
              }
            },
            {
              Sid       = "SetupCheckRemovesItsProbe"
              Effect    = "Allow"
              Action    = ["s3:DeleteObject", "s3:DeleteObjectVersion"]
              Resource  = "${local.bucket_arn}/transcripts/test-setup/*"
              Condition = { StringEquals = { "aws:SourceIdentity" = "anthropic-efs-transcripts-check" } }
            },
            {
              Sid       = "EncryptAndDecryptThroughS3"
              Effect    = "Allow"
              Action    = ["kms:GenerateDataKey", "kms:Decrypt"]
              Resource  = aws_kms_key.retention.arn
              Condition = { StringEquals = { "kms:ViaService" = local.s3_via_service } }
            },
          ]
        })
      }

      # The policy of the role for review files.
      resource "aws_iam_role_policy" "review" {
        name = "anthropic-efs-review-${var.bucket_name}"
        role = aws_iam_role.transcripts_and_review["review"].id
        policy = jsonencode({
          Version = "2012-10-17"
          Statement = [
            {
              Sid      = "ReviewWritesCasesNamingTheKey"
              Effect   = "Allow"
              Action   = "s3:PutObject"
              Resource = "${local.bucket_arn}/review-cases/*"
              Condition = {
                StringEquals = {
                  "s3:x-amz-server-side-encryption"                = "aws:kms"
                  "s3:x-amz-server-side-encryption-aws-kms-key-id" = aws_kms_key.retention.arn
                }
                StringNotEquals = { "aws:SourceIdentity" = "anthropic-efs-review-removal" }
              }
            },
            {
              Sid       = "ReviewReadsCasesAndResponses"
              Effect    = "Allow"
              Action    = "s3:GetObject"
              Resource  = ["${local.bucket_arn}/review-cases/*", "${local.bucket_arn}/review-responses/*"]
              Condition = { StringNotEquals = { "aws:SourceIdentity" = "anthropic-efs-review-removal" } }
            },
            {
              Sid      = "ReviewListsCasesAndResponses"
              Effect   = "Allow"
              Action   = "s3:ListBucket"
              Resource = local.bucket_arn
              Condition = {
                StringLike      = { "s3:prefix" = ["review-cases/*", "review-responses/*"] }
                StringNotEquals = { "aws:SourceIdentity" = "anthropic-efs-review-removal" }
              }
            },
            {
              Sid      = "ReviewCreatesSummariesAndNotices"
              Effect   = "Allow"
              Action   = "s3:PutObject"
              Resource = ["${local.bucket_arn}/review-summaries/*", "${local.bucket_arn}/review-notices/*"]
              Condition = {
                StringEquals = {
                  "s3:x-amz-server-side-encryption"                = "aws:kms"
                  "s3:x-amz-server-side-encryption-aws-kms-key-id" = aws_kms_key.retention.arn
                }
                Null            = { "s3:if-none-match" = "false" }
                StringNotEquals = { "aws:SourceIdentity" = "anthropic-efs-review-removal" }
              }
            },
            {
              Sid      = "ReviewRemovalListsVersions"
              Effect   = "Allow"
              Action   = "s3:ListBucketVersions"
              Resource = local.bucket_arn
              Condition = {
                StringEquals = { "aws:SourceIdentity" = "anthropic-efs-review-removal" }
                StringLike   = { "s3:prefix" = ["review-cases/*", "review-summaries/*", "review-notices/*"] }
              }
            },
            {
              Sid    = "ReviewRemovalDeletesVersions"
              Effect = "Allow"
              Action = "s3:DeleteObjectVersion"
              Resource = [
                "${local.bucket_arn}/review-cases/*",
                "${local.bucket_arn}/review-summaries/*",
                "${local.bucket_arn}/review-notices/*",
              ]
              Condition = { StringEquals = { "aws:SourceIdentity" = "anthropic-efs-review-removal" } }
            },
            {
              Sid       = "EncryptAndDecryptThroughS3"
              Effect    = "Allow"
              Action    = ["kms:GenerateDataKey", "kms:Decrypt"]
              Resource  = aws_kms_key.retention.arn
              Condition = { StringEquals = { "kms:ViaService" = local.s3_via_service } }
            },
          ]
        })
      }

      output "BucketName" {
        description = "The bucket."
        value       = aws_s3_bucket.retention.id
      }

      output "BucketRegion" {
        description = "The region of the bucket and key."
        value       = local.region
      }

      output "KeyArn" {
        description = "The KMS key that encrypts the bucket."
        value       = aws_kms_key.retention.arn
      }

      output "IngestRoleArn" {
        description = "The ingest role."
        value       = aws_iam_role.anthropic["ingest"].arn
      }

      output "ReadRoleArn" {
        description = "The read role."
        value       = aws_iam_role.anthropic["read"].arn
      }

      output "MaintenanceRoleArn" {
        description = "The maintenance role."
        value       = aws_iam_role.anthropic["maintenance"].arn
      }

      output "MediaErasureRoleArn" {
        description = "The media-erasure role."
        value       = aws_iam_role.anthropic["media-erasure"].arn
      }

      output "VerifyRoleArn" {
        description = "The verifier role."
        value       = aws_iam_role.anthropic["verify"].arn
      }

      output "TranscriptsRoleArn" {
        description = "The transcripts role."
        value       = aws_iam_role.transcripts_and_review["transcripts"].arn
      }

      output "ReviewRoleArn" {
        description = "The review role."
        value       = aws_iam_role.transcripts_and_review["review"].arn
      }

      output "TemplateVersion" {
        description = "The version of this file."
        value       = local.template_version
      }
      ```
    </File>
  </Tab>
</Tabs>

## More on customer-held buckets

<CardGroup cols={2}>
  <Card title="Use a customer’s own bucket and key" icon="database" href="https://platform.claude.com/docs/en/manage-claude/enterprise-frontier-safeguards/platforms-customer-bucket">
    When it fits, and what your customer can see.
  </Card>

  <Card title="Set up a customer’s own bucket and key" icon="settings" href="https://platform.claude.com/docs/en/manage-claude/enterprise-frontier-safeguards/platforms-customer-bucket-set-up">
    Bucket, key, and linked workspace.
  </Card>
</CardGroup>