---
title: Enterprise Frontier Safeguards status fields and events
url: https://platform.claude.com/docs/en/manage-claude/enterprise-frontier-safeguards/platforms-status-fields-and-events
description: Look up a customer's status values, features, and status change events when you offer Enterprise Frontier Safeguards.
---

This page lists the [user profile](https://platform.claude.com/docs/en/manage-claude/enterprise-frontier-safeguards/platforms#how-it-works) field and events that report your customers’ status in [Enterprise Frontier Safeguards (EFS)](https://platform.claude.com/docs/en/manage-claude/enterprise-frontier-safeguards/platforms).

## The `programs.efs` field

A customer’s status is in `programs.efs` (csharp, go: `Programs.Efs`) when you retrieve their user profile with `GET /v1/user_profiles/{id}`. Listing user profiles returns that field as `null` (python, rust: `None`; ruby: `nil`; java: `Optional.empty()`).

(See `user_profile_efs_program` on `user_profiles` in [the API reference](https://platform.claude.com/docs/en/api/user_profiles#user_profile_efs_program).)

For an approved user profile, `programs.efs` looks like this:

```json
{
  "status": "active",
  "features": {
    "data_retention_exemption": { "status": "active" },
    "cmek": { "status": "active" },
    "storage": { "status": "active" },
    "human_review_exemption": { "status": "active" }
  }
}
```

The `status` field is `pending`, `active`, or `rejected`, as [Wait for Anthropic’s approval](https://platform.claude.com/docs/en/manage-claude/enterprise-frontier-safeguards/platforms-onboard#check-status) explains.

The `features` field says what the approval covers. Each feature’s `status` is `active` or `inactive`. These are the features and what each lets the customer’s traffic use:

* `data_retention_exemption`: Models that normally [require data retention](https://platform.claude.com/docs/en/manage-claude/api-and-data-retention#model-specific-data-retention-requirements)
* `cmek`: An [encryption key that you or the customer holds](https://platform.claude.com/docs/en/manage-claude/enterprise-frontier-safeguards/customer-managed-keys)
* `storage`: A [bucket that you or the customer holds](https://platform.claude.com/docs/en/manage-claude/enterprise-frontier-safeguards/customer-owned-storage)
* `human_review_exemption`: A workspace with [Anthropic Human Review turned off](https://platform.claude.com/docs/en/manage-claude/enterprise-frontier-safeguards/human-review-and-access-transparency#turn-off-anthropic-human-review)

These rules apply to the field:

* For a customer you marked, all four features usually become `active` within seconds of approval, though it can take a few minutes.
* A feature can become `inactive` while `programs.efs.status` (csharp, go: `Programs.Efs.Status`) stays `active`.
* A status change doesn’t always update the user profile’s `updated_at` (java, php: `updatedAt`; csharp, go: `UpdatedAt`), so that field doesn’t show which customers to check again.
* The `programs.edc` field doesn’t apply. It reports [Enterprise Data Controls](https://platform.claude.com/docs/en/manage-claude/enterprise-frontier-safeguards/human-review-and-access-transparency#enterprise-data-controls), which you can’t offer to your customers.

## Status change events

A `user_profile.program_status_updated` event says that a customer’s EFS status might have changed. Anthropic sends one, for example, when it approves or withdraws approval, when a feature becomes `inactive`, or after you [end EFS for a customer](https://platform.claude.com/docs/en/manage-claude/enterprise-frontier-safeguards/platforms-offboard#remove-a-mark). To subscribe a webhook endpoint and act on each event, follow [Receive status change events](https://platform.claude.com/docs/en/manage-claude/enterprise-frontier-safeguards/platforms-manage-customers#receive-status-change-events).

The event carries no status. Its `data.user_profile_id` names the customer’s user profile:

```json
{
  "type": "event",
  "id": "whe_8c1d3e7a2f9b4d6e0a5c7f1b3d9e2a4c",
  "created_at": "2026-11-20T17:02:41Z",
  "data": {
    "type": "user_profile.program_status_updated",
    "user_profile_id": "uprof_011CZkZCu8hGbp5mYRQgUmz9",
    "id": "uprof_011CZkZCu8hGbp5mYRQgUmz9",
    "organization_id": "org_011CZkZBj9RsYd3wNcHvKq6t"
  }
}
```

You might get several events for one change, with different top-level `id` values, or an event with no visible change in `programs.efs` (csharp, go: `Programs.Efs`).

These changes send no event, so they need a [scheduled check](https://platform.claude.com/docs/en/manage-claude/enterprise-frontier-safeguards/platforms-manage-customers#respond-to-status-changes):

* A change to `pending` because you [mark a customer](https://platform.claude.com/docs/en/manage-claude/enterprise-frontier-safeguards/platforms-onboard#mark-eligible)
* A decline of a user profile without EFS approval
* A change before you register the webhook endpoint or while it’s disabled
* A change whose last delivery retry fails
* A user profile’s deletion

## More on EFS for your customers

<CardGroup cols={3}>
  <Card title="Offer EFS to your customers" icon="shield" href="https://platform.claude.com/docs/en/manage-claude/enterprise-frontier-safeguards/platforms">
    How it works, and which path fits.
  </Card>

  <Card title="Set up your organization" icon="settings" href="https://platform.claude.com/docs/en/manage-claude/enterprise-frontier-safeguards/platforms-set-up">
    Terms, bucket, and workspaces, once.
  </Card>

  <Card title="Troubleshooting" icon="wrench" href="https://platform.claude.com/docs/en/manage-claude/enterprise-frontier-safeguards/platforms-troubleshooting">
    Refused changes, missing controls, and error codes.
  </Card>
</CardGroup>

## More reference

<CardGroup cols={2}>
  <Card title="Workspace and platform rules" icon="sitemap" href="https://platform.claude.com/docs/en/manage-claude/enterprise-frontier-safeguards/platforms-workspace-rules">
    Credentials, Access Transparency, and other platforms.
  </Card>

  <Card title="Bucket lookup and setup files" icon="file" href="https://platform.claude.com/docs/en/manage-claude/enterprise-frontier-safeguards/platforms-customer-bucket-setup-files">
    Find buckets, reuse a linked workspace, and review the files.
  </Card>
</CardGroup>