---
title: Workspace and platform rules for offering Enterprise Frontier Safeguards
url: https://platform.claude.com/docs/en/manage-claude/enterprise-frontier-safeguards/platforms-workspace-rules
description: Look up credentials, workspace choice, Access Transparency, existing workspaces, and other platforms when you offer Enterprise Frontier Safeguards.
---

This page lists the credential, workspace, and platform rules for offering [Enterprise Frontier Safeguards (EFS)](https://platform.claude.com/docs/en/manage-claude/enterprise-frontier-safeguards/platforms) to your customers.

## Credentials for onboarding calls

Onboarding calls are the user profile and eligibility list calls that [onboard a customer](https://platform.claude.com/docs/en/manage-claude/enterprise-frontier-safeguards/platforms-onboard). They work with a credential for any workspace in the organization that carries your customers’ traffic.

Use one of these credentials:

* **On your own machine:** [CLI sign-in](https://platform.claude.com/docs/en/cli-sdks-libraries/cli/authentication)
* **For a workload:** A [Workload Identity Federation](https://platform.claude.com/docs/en/manage-claude/workload-identity-federation#set-up-federation) token with the `workspace:developer` scope

## The workspace for a request

A Messages API request goes through the workspace that its credential acts on. A request through the wrong workspace can succeed without EFS. Choose that workspace by the kind of credential:

* **CLI sign-in:** [Sign in under a CLI profile for that workspace](https://platform.claude.com/docs/en/cli-sdks-libraries/cli/authentication#switch-between-workspaces), activate it with `ant profile activate <profile>`, and confirm with `ant auth status`.
* **Federation token:** If your federation rule covers more than one workspace, set `workspace_id` in the [federation token exchange](https://platform.claude.com/docs/en/manage-claude/workload-identity-federation#authenticate-from-your-workload).
* **A credential for more than one workspace:** Choose the workspace with the `anthropic-workspace-id` header.
* **A Developer API key for one workspace:** The [key’s scope](https://platform.claude.com/docs/en/manage-claude/api-keys#scope) sets the workspace.

## When and where Access Transparency turns on

Access Transparency is a Compliance API record of access to your data by Anthropic personnel, for [everything that Access Transparency covers](https://platform.claude.com/docs/en/manage-claude/access-transparency#what-access-transparency-covers). Where they differ, the rules in this section replace those on the [Access Transparency](https://platform.claude.com/docs/en/manage-claude/access-transparency) page and in the EFS guide’s [Check Access Transparency](https://platform.claude.com/docs/en/manage-claude/enterprise-frontier-safeguards/human-review-and-access-transparency#check-access-transparency) section.

These rules apply on Claude Platform, Claude Platform on AWS, and Claude Models on Google Cloud (Anthropic managed). Access Transparency turns on permanently for one workspace at a time in the organization that carries your customers’ traffic:

| Topic | Rule |
| ----- | ----- |
| What turns it on | Turning on EFS or turning off [Anthropic Human Review](https://platform.claude.com/docs/en/manage-claude/enterprise-frontier-safeguards/human-review-and-access-transparency#turn-off-anthropic-human-review) for a workspace, new or existing.<br />Attaching a bucket or a customer-managed key. Anthropic can refuse either while Human Review is on.<br />It doesn’t turn on when you only register a bucket. |
| Where it’s on | That workspace only. Your other workspaces get no records unless Access Transparency is already on for your whole organization. |
| When it starts recording | Up to 2 hours after it turns on, in new workspaces too. Access in those hours might get no record. |
| A new workspace | A workspace you create with EFS on has Access Transparency on before its first request, but recording can still start up to 2 hours later. |
| A workspace that already carries traffic | Requests sent soon after Access Transparency turns on can stay uncovered for as long as they’re kept. Moving that traffic to a new workspace avoids this lasting gap. |

## Existing workspaces and Legacy ZDR

If the workspace is linked to one customer, follow the [rules for linked workspaces](https://platform.claude.com/docs/en/manage-claude/enterprise-frontier-safeguards/platforms-customer-bucket-setup-files#existing-linked-workspace). If it’s on [Legacy zero data retention (Legacy ZDR)](https://platform.claude.com/docs/en/manage-claude/enterprise-frontier-safeguards/faq#glossary), you can’t turn on EFS for it, so [create a new workspace](https://platform.claude.com/docs/en/manage-claude/enterprise-frontier-safeguards/platforms-set-up#set-up-key-and-bucket).

Otherwise, these steps turn on EFS in any existing workspace except the Default Workspace:

<Steps>
  <Step title="Check what changes">
    Read [what turning on EFS changes](https://platform.claude.com/docs/en/manage-claude/enterprise-frontier-safeguards/platforms-set-up#set-up-key-and-bucket). If the workspace carries traffic, also read [when Access Transparency turns on](https://platform.claude.com/docs/en/manage-claude/enterprise-frontier-safeguards/platforms-workspace-rules#when-it-turns-on).
  </Step>

  <Step title="Get the user profiles approved">
    If the workspace carries traffic, get its customers’ user profiles approved and [send their IDs](https://platform.claude.com/docs/en/manage-claude/enterprise-frontier-safeguards/platforms-onboard#name-the-customer). Move any other traffic out. Once EFS is on, Anthropic can refuse requests without an approved ID.
  </Step>

  <Step title="Turn on EFS">
    On the workspace’s **Data retention** page in the Claude Console, select **Enterprise Frontier Safeguards**, your bucket for [both storage settings](https://platform.claude.com/docs/en/manage-claude/enterprise-frontier-safeguards/customer-owned-storage#the-two-storage-settings), and your key if you use one. Then, save. If the page asks about your end users, answer as in [Create the workspace](https://platform.claude.com/docs/en/manage-claude/enterprise-frontier-safeguards/platforms-set-up?method=console#console-workspace).

    With the Admin API, turn on EFS in one request that [attaches the bucket and turns off Human Review](https://platform.claude.com/docs/en/manage-claude/enterprise-frontier-safeguards/external-storage?cloud=claude\&method=api#api-attach). In that request, [name the same bucket in both storage fields](https://platform.claude.com/docs/en/manage-claude/enterprise-frontier-safeguards/external-storage?cloud=claude\&method=api#api-attach-transcripts), `safeguards_storage` (java, php: `safeguardsStorage`; csharp, go: `SafeguardsStorage`) and `transcripts_storage` (java, php: `transcriptsStorage`; csharp, go: `TranscriptsStorage`).
  </Step>
</Steps>

## Traffic that includes PHI

To [keep protected health information (PHI) out of EFS](https://platform.claude.com/docs/en/manage-claude/enterprise-frontier-safeguards/setup-console#phi), use two organizations for your customers’ traffic:

* **Current organization:** Continues to carry traffic with PHI and doesn’t get EFS.
* **Second organization:** Carries traffic without PHI. It’s set to **Customer use** and is separate from your internal organization.

If the Verification Portal offers an organization for customer use, create or link the second organization there. Otherwise, ask your Anthropic account team. After you accept the terms, set up EFS and onboard customers in the second organization.

## Setup on other platforms

On Claude Models on Google Cloud (Anthropic managed) and Claude Platform on AWS, an [approved company](https://platform.claude.com/docs/en/manage-claude/enterprise-frontier-safeguards/platforms#become-a-platform-provider) doesn’t need to request access to EFS. These steps start the setup:

<Steps>
  <Step title="Accept the terms">
    As an admin, go to the Console’s [Grants or Programs](https://platform.claude.com/settings/grants) page and click **Open Verification Portal**. Then, follow [Accept the terms on Claude Models on Google Cloud (Anthropic managed)](https://platform.claude.com/docs/en/manage-claude/enterprise-frontier-safeguards/setup-claude-models-on-google-cloud-anthropic-managed#accept-the-terms) or [Accept the terms on Claude Platform on AWS](https://platform.claude.com/docs/en/manage-claude/enterprise-frontier-safeguards/setup-claude-platform-on-aws#accept-the-terms).
  </Step>

  <Step title="Contact your account team">
    Ask your Anthropic account team for the remaining setup steps. Start those steps only after the team confirms that your organization can offer EFS to your customers.
  </Step>
</Steps>

Four more things differ on these platforms:

* To use EFS for your own team’s work in an [internal organization](https://platform.claude.com/docs/en/manage-claude/enterprise-frontier-safeguards/platforms-internal-organization), contact your account team instead of using the portal.
* To use [one user profile for your whole application](https://platform.claude.com/docs/en/manage-claude/enterprise-frontier-safeguards/platforms-whole-application), ask your account team before you create any user profiles.
* To set up a customer’s [own bucket and key](https://platform.claude.com/docs/en/manage-claude/enterprise-frontier-safeguards/platforms-customer-bucket), ask your account team for the steps before the customer creates anything.
* To get the [eligibility list](https://platform.claude.com/docs/en/manage-claude/enterprise-frontier-safeguards/platforms-onboard#check-eligibility), download it with the API from a Claude Platform organization that’s approved to offer EFS and has accepted the EFS terms. Your account team can also send the file.

## More on EFS for your customers

<CardGroup cols={3}>
  <Card title="Offer EFS to your customers" icon="shield" href="https://platform.claude.com/docs/en/manage-claude/enterprise-frontier-safeguards/platforms">
    How it works, and which path fits.
  </Card>

  <Card title="Set up your organization" icon="settings" href="https://platform.claude.com/docs/en/manage-claude/enterprise-frontier-safeguards/platforms-set-up">
    Terms, bucket, and workspaces, once.
  </Card>

  <Card title="Troubleshooting" icon="wrench" href="https://platform.claude.com/docs/en/manage-claude/enterprise-frontier-safeguards/platforms-troubleshooting">
    Refused changes, missing controls, and error codes.
  </Card>
</CardGroup>

## More reference

<CardGroup cols={2}>
  <Card title="Status fields and events" icon="book" href="https://platform.claude.com/docs/en/manage-claude/enterprise-frontier-safeguards/platforms-status-fields-and-events">
    Status values, features, and the change event.
  </Card>

  <Card title="Bucket lookup and setup files" icon="file" href="https://platform.claude.com/docs/en/manage-claude/enterprise-frontier-safeguards/platforms-customer-bucket-setup-files">
    Find buckets, reuse a linked workspace, and review the files.
  </Card>
</CardGroup>
