---
title: Human Review and Access Transparency
url: https://platform.claude.com/docs/en/manage-claude/enterprise-frontier-safeguards/human-review-and-access-transparency
description: Turn off Anthropic Human Review and check your record of Anthropic's access to your data.
---

<Warning>
  Enterprise Data Controls is in beta on Claude Platform. It’s available under your agreement with Anthropic, such as the Internal use only terms, the [Commercial Terms of Service](https://www.anthropic.com/legal/commercial-terms), and the [Service Specific Terms](https://www.anthropic.com/legal/service-specific-terms).
</Warning>

Anthropic’s automated safety monitoring checks your prompts and responses, and a small, specialized team at Anthropic can review what it finds. This is called Anthropic Human Review, and it’s on by default for new workspaces that use Anthropic-managed storage.

On Claude Platform, Enterprise Data Controls allows you to [turn off Anthropic Human Review](https://platform.claude.com/docs/en/manage-claude/enterprise-frontier-safeguards/human-review-and-access-transparency#turn-off-anthropic-human-review) on Anthropic-managed storage. [Enterprise Frontier Safeguards (EFS)](https://platform.claude.com/docs/en/manage-claude/enterprise-frontier-safeguards/overview) allows you to [bring your own storage](https://platform.claude.com/docs/en/manage-claude/enterprise-frontier-safeguards/customer-owned-storage) and [do your own review](https://platform.claude.com/docs/en/manage-claude/enterprise-frontier-safeguards/flagged-cases). Eligible enterprise organizations on Claude Platform can get both by accepting the terms from the [Programs](https://platform.claude.com/settings/programs) page in the Claude Console. Before you accept, read [What getting access changes](https://platform.claude.com/docs/en/manage-claude/enterprise-frontier-safeguards/setup-console#what-getting-access-changes).

[Access Transparency](https://platform.claude.com/docs/en/manage-claude/enterprise-frontier-safeguards/human-review-and-access-transparency#check-access-transparency) gives you a record each time someone at Anthropic views your data. Access Transparency does not cover every piece of data in your organization. See [what Access Transparency doesn’t cover](https://platform.claude.com/docs/en/manage-claude/access-transparency#what-access-transparency-does-not-cover).

## When does automated safety monitoring access your data?

The following table shows how and when automated safety monitoring and Anthropic Human Review can access your data:

| Who | When | What record you get |
| ----- | ----- | ----- |
| Automated safety monitoring systems | Every workspace with Anthropic-managed storage or Enterprise Frontier Safeguards. Not on workspaces on **Legacy ZDR**. These systems check your prompts and responses for misuse. This check is fully automated, so no person sees your content at this step. | No [`anthropic_access` event](https://platform.claude.com/docs/en/manage-claude/enterprise-frontier-safeguards/human-review-and-access-transparency#check-access-transparency). |
| A small, specialized team of approved reviewers at Anthropic | Only while Anthropic Human Review is on. Only this team reviews what automated safety monitoring finds. See [reason codes](https://platform.claude.com/docs/en/manage-claude/access-transparency#reason-codes) for the types of reasons Anthropic would access content. | An `anthropic_access` event each time someone views your data, where [Access Transparency covers](https://platform.claude.com/docs/en/manage-claude/access-transparency#what-access-transparency-covers) the access. |

With [customer-owned storage](https://platform.claude.com/docs/en/manage-claude/enterprise-frontier-safeguards/customer-owned-storage), Anthropic’s systems write your Sealed Safety Data to your bucket and read it back to run automated safety monitoring. For an Amazon S3 bucket, see [Anthropic’s calls in AWS CloudTrail](https://platform.claude.com/docs/en/manage-claude/enterprise-frontier-safeguards/external-storage-manage#cloudtrail).

## Turn off Anthropic Human Review

<Note>
  If you have configured Enterprise Frontier Safeguards for a workspace, your own team gets a [Safety Case](https://platform.claude.com/docs/en/manage-claude/enterprise-frontier-safeguards/flagged-cases) to review instead of Anthropic’s team. Ensure you have read [Review Safety Cases](https://platform.claude.com/docs/en/manage-claude/enterprise-frontier-safeguards/flagged-cases#where-cases-arrive) before turning off Anthropic Human Review.
</Note>

You can use the [Batch API](https://platform.claude.com/docs/en/build-with-claude/batch-processing) with Anthropic Human Review off, unless your organization has a [Legacy Zero Data Retention (ZDR) arrangement](https://platform.claude.com/docs/en/manage-claude/api-and-data-retention#frequently-asked-questions). That exception includes workspaces that have moved to Enterprise Frontier Safeguards. If it applies to you, use the Messages API instead, or send batches from a workspace with Anthropic Human Review on.

Anthropic stores batches whether Anthropic Human Review is on or off. That includes [workspaces that use Enterprise Frontier Safeguards](https://platform.claude.com/docs/en/manage-claude/enterprise-frontier-safeguards/faq#data-and-retention), where your team can’t review batch requests.

[App Attest](https://platform.claude.com/docs/en/manage-claude/app-attest) doesn’t work in a workspace with Anthropic Human Review off.

Turning off Anthropic Human Review stops Claude Managed Agents dreams in the workspace and can stop new and existing sessions. Before you turn it off, read [Limits on Claude Managed Agents](https://platform.claude.com/docs/en/manage-claude/enterprise-frontier-safeguards/human-review-and-access-transparency#managed-agents-limits).

To configure Anthropic Human Review for a workspace, go to the [Data retention](https://platform.claude.com/data-controls/retention) page as an Organization Admin. A change can take up to 2 hours to apply. Workspaces that use Enterprise Frontier Safeguards always have Anthropic Human Review off. On Claude Models on Google Cloud (Anthropic managed) and Claude Platform on AWS, using Enterprise Frontier Safeguards is the only way to turn it off.

You can enforce Anthropic Human Review settings across your new workspaces by [setting a workspace policy](https://platform.claude.com/docs/en/manage-claude/enterprise-frontier-safeguards/setup-console#set-organization-defaults) on your organization’s [Data retention](https://platform.claude.com/data-controls/retention) page.

For more, see [Set up Enterprise Frontier Safeguards on Claude Platform](https://platform.claude.com/docs/en/manage-claude/enterprise-frontier-safeguards/setup-console), [Turn on EFS on Claude Platform on AWS](https://platform.claude.com/docs/en/manage-claude/enterprise-frontier-safeguards/setup-claude-platform-on-aws#turn-on-efs-for-a-workspace), or [Turn on EFS on Claude Models on Google Cloud (Anthropic managed)](https://platform.claude.com/docs/en/manage-claude/enterprise-frontier-safeguards/setup-claude-models-on-google-cloud-anthropic-managed#turn-on-efs-for-a-workspace).

### Limits on Claude Managed Agents

In a workspace with Anthropic Human Review off, Anthropic’s Claude Managed Agents service runs sessions only if all of these are true:

* You use Claude Platform directly, not through a cloud provider.
* The workspace uses Enterprise Frontier Safeguards for your own organization, not to [offer it to your customers](https://platform.claude.com/docs/en/manage-claude/enterprise-frontier-safeguards/platforms).
* The workspace has no [user profile attached](https://platform.claude.com/docs/en/manage-claude/user-profiles/attribute-requests#if-a-workspace-has-a-profile-attached).

[Dreams](https://platform.claude.com/docs/en/managed-agents/dreams) don’t run in any workspace with Anthropic Human Review off.

If a workspace can’t run sessions, creating one or sending one a message usually returns a 400 error with the code `workspace_human_review_disabled`. In some workspaces, the request succeeds and the session fails when it runs. To avoid these limits, use a workspace that has Anthropic Human Review on.

Anthropic stores each session’s data, including its prompts and responses, and [Enterprise Frontier Safeguards doesn’t cover that data](https://platform.claude.com/docs/en/manage-claude/enterprise-frontier-safeguards/faq#data-and-retention).

## Check Access Transparency

Access Transparency gives you a record whenever someone at Anthropic views your data. These records come through as `anthropic_access` events in your Compliance API Activity Feed. For the boundaries of what’s recorded, see [what Access Transparency covers](https://platform.claude.com/docs/en/manage-claude/access-transparency#what-access-transparency-covers).

With Enterprise Frontier Safeguards or Enterprise Data Controls, Access Transparency turns on automatically on these platforms, and you can’t turn it off:

* **Claude Platform or Claude Models on Google Cloud (Anthropic managed):** It turns on for one workspace at a time, when you turn on EFS, attach a customer-managed key, or turn off Anthropic Human Review for that workspace.
* **Claude Platform on AWS:** It turns on for one workspace at a time, when you turn on EFS for the workspace or attach a customer-managed key to it.
* **Any of these, if you offer EFS to your customers:** [Different Access Transparency rules](https://platform.claude.com/docs/en/manage-claude/enterprise-frontier-safeguards/platforms-workspace-rules#when-it-turns-on) apply only in the organization that carries your customers’ traffic.

Your other workspaces get no records unless Access Transparency is on for your entire organization.

After it turns on, it starts recording within 2 hours.

The Compliance API must be on for you to read these events.

If you turn the Compliance API off, Anthropic keeps recording Access Transparency events, and you can read them once you turn it back on. Your organization’s other activity isn’t recorded while it’s off and can’t be recovered later.

To read your Access Transparency events, you need a key that can read the Activity Feed. If you use Claude Platform on AWS, skip to [On Claude Platform on AWS](https://platform.claude.com/docs/en/manage-claude/enterprise-frontier-safeguards/human-review-and-access-transparency#check-access-transparency-on-aws).

<Steps>
  <Step title="Create a key">
    [Set up the Compliance API](https://platform.claude.com/docs/en/manage-claude/compliance-api-access) and create a Compliance Access Key or an Admin API key that can read the Activity Feed.
  </Step>

  <Step title="Read anthropic_access events">
    Read `anthropic_access` events from your [Activity Feed](https://platform.claude.com/docs/en/manage-claude/compliance-activity-feed).
  </Step>
</Steps>

On Claude Platform, an empty result says nothing about data in customer-owned storage, because there’s currently no Access Transparency record for that data. For what AWS CloudTrail in your AWS account records about your bucket, see [Anthropic’s calls in AWS CloudTrail](https://platform.claude.com/docs/en/manage-claude/enterprise-frontier-safeguards/external-storage-manage#cloudtrail).

Here’s how to read the result:

* **No `anthropic_access` events:** Your Activity Feed shows no access to your data by Anthropic personnel, for everything [Access Transparency covers](https://platform.claude.com/docs/en/manage-claude/access-transparency#what-access-transparency-covers). An event can arrive up to 2 business days after the access it records.
* **An `anthropic_access` event:** Someone at Anthropic viewed your data. Look up its reason in the [reason codes](https://platform.claude.com/docs/en/manage-claude/access-transparency#reason-codes).

To verify the events themselves, see [Verify Access Transparency events with the transparency log](https://platform.claude.com/docs/en/manage-claude/access-transparency-log).

### On Claude Platform on AWS

On Claude Platform on AWS, you [sign each request with your AWS credentials](https://platform.claude.com/docs/en/build-with-claude/claude-platform-on-aws#sig-v4-authentication) instead of using a Compliance API key. To read your Activity Feed, send a `GET` request over HTTPS with these parts:

* **Host:** `aws-external-anthropic.{region}.api.aws`, where `{region}` is the region of one of your workspaces.
* **Path:** `/v1/compliance/activities`.
* **Header:** `anthropic-version: 2023-06-01`.
* **Filter (optional):** `activity_types%5B%5D=anthropic_access` in the query string, to get only Access Transparency events. Keep the brackets encoded, or the signature won’t match.

Your IAM principal needs the `aws-external-anthropic:ListComplianceActivities` action.

Here’s how to read the response:

* **A list, even an empty one:** The Compliance API is on. An event can take up to 2 business days to appear.
* **An `anthropic_access` event:** Someone at Anthropic viewed your data. The [reason codes](https://platform.claude.com/docs/en/manage-claude/access-transparency#reason-codes) explain why.
* **A 400 error, `Compliance API is not enabled for this organization`:** The Compliance API is off. Turn it on with the **Compliance API** toggle, wait about 1 minute, then send the Activity Feed request again.

To turn on the Compliance API, use the **Compliance API** toggle on the [Compliance](https://platform.claude.com/data-controls/compliance) page in the Claude Console. Your IAM principal needs the `aws-external-anthropic:UpdateComplianceSettings` action on `Resource: "*"`. The `AnthropicFullAccess` policy includes this action.

## Next steps

<CardGroup cols={2}>
  <Card title="Review Safety Cases" icon="file" href="https://platform.claude.com/docs/en/manage-claude/enterprise-frontier-safeguards/flagged-cases">
    Review what automated safety monitoring finds, with your own team.
  </Card>

  <Card title="Check your setup" icon="check" href="https://platform.claude.com/docs/en/manage-claude/enterprise-frontier-safeguards/setup-console#check-your-setup">
    On Claude Platform, check that Sealed Safety Data reaches your bucket before you start production use.
  </Card>
</CardGroup>
