---
title: Review Safety Cases
url: https://platform.claude.com/docs/en/manage-claude/enterprise-frontier-safeguards/flagged-cases
description: How your team receives, investigates, and responds to the Safety Cases that Anthropic sends, and where to get help.
---

<Warning>
  Enterprise Frontier Safeguards is in beta. It’s available under your agreement with Anthropic, such as the Internal use only terms, the [Commercial Terms of Service](https://www.anthropic.com/legal/commercial-terms), and the [Service Specific Terms](https://www.anthropic.com/legal/service-specific-terms).
</Warning>

Automated safety monitoring checks your prompts and responses for signs of serious misuse, such as attempts to develop offensive cyber or biological capabilities. Enterprise Frontier Safeguards requires [Anthropic Human Review](https://platform.claude.com/docs/en/manage-claude/enterprise-frontier-safeguards/human-review-and-access-transparency#turn-off-anthropic-human-review) to be off. With it off, a potential violation of Anthropic’s Usage Policy that automated safety monitoring finds can become a Safety Case that your own team reviews. Anthropic expects Safety Cases to be rare for most organizations.

## How Safety Case review works

1. **[Anthropic sends you a Safety Case](https://platform.claude.com/docs/en/manage-claude/enterprise-frontier-safeguards/flagged-cases#where-cases-arrive).**
2. **[You review it](https://platform.claude.com/docs/en/manage-claude/enterprise-frontier-safeguards/flagged-cases#read-a-case)** to see which messages it covers and what kind of risk it reports.
3. **[You investigate](https://platform.claude.com/docs/en/manage-claude/enterprise-frontier-safeguards/flagged-cases#investigate)**, with your own logs and the Transcripts.
4. **[You respond](https://platform.claude.com/docs/en/manage-claude/enterprise-frontier-safeguards/flagged-cases#respond-to-a-case)** to confirm that you investigated.
5. **[Anthropic closes the Safety Case](https://platform.claude.com/docs/en/manage-claude/enterprise-frontier-safeguards/flagged-cases#after-you-respond).**

## Get Safety Cases

Safety Cases can reach you in two ways: as files in your own storage and through the API.

On [platforms that have the Safety Cases API](https://platform.claude.com/docs/en/manage-claude/enterprise-frontier-safeguards/safety-cases-api#feature-availability), keep the Compliance API on, even if you use only files (see [Set up the Compliance API](https://platform.claude.com/docs/en/manage-claude/compliance-api-access#set-up-the-compliance-api)). The effects of turning it off include these:

* **Safety Cases:** While the Compliance API is off, you get no Safety Cases for a workspace that has no [Case bucket](https://platform.claude.com/docs/en/manage-claude/enterprise-frontier-safeguards/faq#glossary).
* **Transcripts:** On Claude Platform, a request that you send while the Compliance API is off has no [Transcript](https://platform.claude.com/docs/en/manage-claude/enterprise-frontier-safeguards/safety-case-files#transcript) in your Case bucket or through the Safety Cases API.

### In your own storage

Anthropic writes readable Safety Cases and Transcripts to a [bucket in your own cloud account](https://platform.claude.com/docs/en/manage-claude/enterprise-frontier-safeguards/customer-owned-storage#what-is-stored), called a Case bucket. To select one:

1. Read [Transcripts and Safety Cases in your bucket](https://platform.claude.com/docs/en/manage-claude/enterprise-frontier-safeguards/external-storage#case-and-transcript-bucket) before you select a bucket. Not every Amazon S3 bucket can receive Safety Cases.
2. For each workspace, select the bucket under **Safety Case and Transcript storage** in the Claude Console.

When Anthropic sends you a Safety Case, it adds [Safety Case files](https://platform.claude.com/docs/en/manage-claude/enterprise-frontier-safeguards/safety-case-files) to your storage.

Two limits apply:

* You get Safety Case files only for a workspace that has a [safety data bucket](https://platform.claude.com/docs/en/manage-claude/enterprise-frontier-safeguards/faq#glossary) (see [Set up customer-owned storage](https://platform.claude.com/docs/en/manage-claude/enterprise-frontier-safeguards/external-storage)). That bucket holds Sealed Safety Data, which your team can’t read. You select it under **Sealed Safety Data storage**, which is a separate setting from **Safety Case and Transcript storage**.
* On Claude Platform, you also get Safety Case files only for messages that you send after the workspace starts using its safety data bucket.

### Through the API

The [Safety Cases API](https://platform.claude.com/docs/en/manage-claude/enterprise-frontier-safeguards/safety-cases-api) serves the same Safety Cases over HTTP, so that you can read and respond to them. The API is in beta and is available on [select platforms](https://platform.claude.com/docs/en/manage-claude/enterprise-frontier-safeguards/safety-cases-api#feature-availability).

### Which Safety Cases you get

You get Safety Cases only for workspaces without Anthropic Human Review.

If you send messages with a [user profile](https://platform.claude.com/docs/en/manage-claude/user-profiles), the workspace needs a [Case bucket](https://platform.claude.com/docs/en/manage-claude/enterprise-frontier-safeguards/faq#glossary). Without one, you get no Safety Cases for those messages.

On Claude Platform, a Case bucket is otherwise optional. For other platforms, see “Case bucket” in the [Enterprise Frontier Safeguards glossary](https://platform.claude.com/docs/en/manage-claude/enterprise-frontier-safeguards/faq#glossary).

If the workspace runs [Claude Managed Agents sessions](https://platform.claude.com/docs/en/manage-claude/enterprise-frontier-safeguards/flagged-cases#managed-agents-sessions), Anthropic recommends a Case bucket. Without one, you can’t review some of a session’s flagged messages.

### How you know when a Safety Case is created

Anthropic doesn’t notify you automatically when it creates a Safety Case. Monitor your storage or [poll the API](https://platform.claude.com/docs/en/manage-claude/enterprise-frontier-safeguards/safety-cases-api#poll) for Safety Cases, so that you can respond quickly. See [Alerts for new files](https://platform.claude.com/docs/en/manage-claude/enterprise-frontier-safeguards/safety-case-files#alerts) for ways to send an alert to your SIEM or ticketing system based on storage updates.

## Review a Safety Case

### What a Safety Case includes

Each Safety Case includes:

* Its ID
* The policy category, such as `cyber` or `bio`
* The ID of each message, and where to find its Transcript
* The workspace that sent the messages, and sometimes the user profiles that sent them

In your bucket, a Safety Case is a JSON file. [Safety Case file](https://platform.claude.com/docs/en/manage-claude/enterprise-frontier-safeguards/safety-case-files#safety-case-file) describes its fields.

Through the API, [list your Safety Cases](https://platform.claude.com/docs/en/manage-claude/enterprise-frontier-safeguards/safety-cases-api#poll), then [read each message](https://platform.claude.com/docs/en/manage-claude/enterprise-frontier-safeguards/safety-cases-api#read-a-message). The API returns each message’s sender, if Anthropic recorded one.

### Investigate a Safety Case

Most Safety Cases come down to one of four outcomes:

| What you find | What to do |
| ----- | ----- |
| **Authorized work.** For example, your red team ran a penetration test under the Cyber Verification Program. | Confirm it with the team that owns the work. Respond with `no_violation`. |
| **An employee or user acting on their own, against policy.** They broke your policies or Anthropic’s Usage Policy without your organization’s approval. | Remove their access and follow your own process. Respond with `violation`. |
| **An external user or a stolen credential.** | Block the user or rotate the key. Respond with `violation`. |
| **A false positive.** Automated safety monitoring misread the intent or the content. | Nothing to fix. Respond with `no_violation`. |

Who you involve, including HR, legal, or a manager, is up to your own process.

<Note>
  Be careful when you put these Transcripts into Claude or another AI model. They can lead to another Safety Case.
</Note>

### Review a message from a Claude Managed Agents session

If a flagged message comes from Anthropic’s [Claude Managed Agents](https://platform.claude.com/docs/en/managed-agents/overview) service, its Transcript has the session’s ID in place of the prompt and response. To see what the session did:

1. Get the session’s ID from the [Transcript file](https://platform.claude.com/docs/en/manage-claude/enterprise-frontier-safeguards/safety-case-files#transcript) or by [reading the message through the API](https://platform.claude.com/docs/en/manage-claude/enterprise-frontier-safeguards/safety-cases-api#read-a-message).
2. With a Developer API key that can view sessions in the Safety Case’s workspace, [list the session’s events](https://platform.claude.com/docs/en/managed-agents/events-and-streaming#list-past-events).
3. If the session has threads, also [list each thread’s events](https://platform.claude.com/docs/en/managed-agents/session-threads#session-thread-events).

Review the whole session. The events aren’t a complete record of Claude’s input and output, so they might not include the flagged content.

Anthropic recommends keeping the session until you respond, because [deleting a session](https://platform.claude.com/docs/en/managed-agents/session-operations#deleting-a-session) permanently deletes its events.

## Respond to a Safety Case

Respond within 7 calendar days of the Safety Case’s `created_at`, the time when Anthropic sent it. By responding, you confirm that you have investigated and identified the cause and, if there was a violation, taken steps to ensure it does not happen again.

Your Safety Case Response says whether you found a violation. You don’t need to share names, evidence, or Transcripts with Anthropic. Any information you choose to share with Anthropic as part of your response becomes part of the Safety Case. A response closes the Safety Case, so you can’t change it or add to it later.

You can respond in either of two ways. Use one of them for each Safety Case, because Anthropic counts the first response.

### Option 1: Write a response file

Write a [response file](https://platform.claude.com/docs/en/manage-claude/enterprise-frontier-safeguards/safety-case-files#response-file) to the bucket that holds your Safety Cases. Its path depends on your storage provider:

* **Amazon S3:** `review-responses/<case_id>.json`
* **Google Cloud Storage bucket set up with the Terraform file from the Claude Console:** `<organization ID>/review-responses/<case_id>.json`

Check the file against [Rules for a valid file](https://platform.claude.com/docs/en/manage-claude/enterprise-frontier-safeguards/safety-case-files#response-file-rules), because only a valid file counts.

### Option 2: Respond through the API

Send one request to [respond to the Safety Case](https://platform.claude.com/docs/en/manage-claude/enterprise-frontier-safeguards/safety-cases-api#respond).

### After you respond

When Anthropic reads a valid response, it closes the Safety Case. A close reason of `responded` confirms that Anthropic has received your response. Through the API, the Safety Case closes at once. If a Safety Case is still open a day after you wrote a file, see [Why a Safety Case stays open](https://platform.claude.com/docs/en/manage-claude/enterprise-frontier-safeguards/safety-case-files#still-open).

If Anthropic needs more information from you about your response, it sends a Safety Notice (see [Poll for Safety Notices](https://platform.claude.com/docs/en/manage-claude/enterprise-frontier-safeguards/safety-cases-api#poll-for-notices)), or your Anthropic account team contacts you.

## If Anthropic takes action

Enterprise Frontier Safeguards doesn’t change Anthropic’s [Usage Policy](https://www.anthropic.com/legal/aup) or the standard for enforcing it. Anthropic reserves enforcement for clear, intentional harm.

### If you don’t respond

Responding promptly can help keep your account in good standing. If 7 calendar days pass with no valid response, Anthropic closes the Safety Case. If a Safety Case stays unanswered, Anthropic may suspend access.

### If Anthropic suspends access

In the rare case that automated safety monitoring finds clear, intentional harm, Anthropic can suspend access to limit further harm while you investigate. A suspension can be as narrow as one user or user profile. The Safety Case can name the user profile if you send one. To ask for access back, contact your Anthropic account team. If the Safety Case is open, also respond to it. While your whole organization is suspended, the Safety Cases API refuses your key.

## Best practices

* **Log message IDs.** To trace a message to its sender, Anthropic recommends logging the `id` (`msg_...`) of each Messages API response with your own user ID. It often makes sense to start on this early, because your logs only cover requests from then on. You can also set `metadata.user_id` to an opaque ID, which comes back in the Transcript.
* **Save the Transcripts you need.** Transcripts expire (see [What’s in the bucket](https://platform.claude.com/docs/en/manage-claude/enterprise-frontier-safeguards/safety-case-files#whats-in-the-bucket)).

## Reach out for help

Your Anthropic account team is your contact for Safety Cases. Quote the Safety Case’s ID so that Anthropic can find the right Safety Case. You do not need to quote or provide a Transcript.

With no Anthropic Human Review, the people at Anthropic who handle a Safety Case see limited details, such as its ID, its category, and any proposed action. They can’t read your Transcripts.

* **You need more time:** Tell your Anthropic account team before the 7 days end. The Safety Case still closes on time.
* **You think a Safety Case is wrong:** Respond with `no_violation`.

## Questions and troubleshooting

<AccordionGroup>
  <Accordion title="Does your team need 24/7 coverage?">
    Anthropic expects Safety Cases to be rare. The coverage that you need depends on whether your company confirmed the [program requirements](https://platform.claude.com/docs/en/manage-claude/enterprise-frontier-safeguards/setup-console#program-requirements) when it accepted the terms:

    * **It did:** Respond to Anthropic’s alerts within 48 hours and report back within 7 days. If your company [applied in the Verification Portal](https://platform.claude.com/docs/en/manage-claude/enterprise-frontier-safeguards/apply), its security contact also has to be reachable 24/7 for these alerts.
    * **It didn’t:** Anthropic doesn’t ask for 24/7 coverage, and you have days, not hours, to respond. Send alerts to a queue that someone checks every working day.
  </Accordion>

  <Accordion title="Can you test the process before a real Safety Case arrives?">
    Ask your Anthropic account team whether a test Safety Case is available for your organization.
  </Accordion>

  <Accordion title="Does Anthropic send webhooks for Safety Cases?">
    No. [Monitor your bucket](https://platform.claude.com/docs/en/manage-claude/enterprise-frontier-safeguards/flagged-cases#set-up-alerts) or [poll the Safety Cases API](https://platform.claude.com/docs/en/manage-claude/enterprise-frontier-safeguards/safety-cases-api#poll) instead.
  </Accordion>

  <Accordion title="Who reviews when Anthropic Human Review is on?">
    A small, specialized team at Anthropic can review what automated safety monitoring finds. You can keep Anthropic Human Review on only for a workspace on Anthropic-managed storage. Enterprise Frontier Safeguards requires it to be off.
  </Accordion>
</AccordionGroup>

## Next steps

<CardGroup cols={2}>
  <Card title="Check your setup" icon="check" href="https://platform.claude.com/docs/en/manage-claude/enterprise-frontier-safeguards/setup-console#check-your-setup">
    On Claude Platform, check that your setup works before you start production use.
  </Card>

  <Card title="Set up customer-owned storage" icon="database" href="https://platform.claude.com/docs/en/manage-claude/enterprise-frontier-safeguards/external-storage">
    Keep your Sealed Safety Data in storage in your own cloud account.
  </Card>

  <Card title="Human Review and Access Transparency" icon="shield" href="https://platform.claude.com/docs/en/manage-claude/enterprise-frontier-safeguards/human-review-and-access-transparency">
    See who at Anthropic reviews your data, and what record you get.
  </Card>
</CardGroup>