---
title: Safety Case files
url: https://platform.claude.com/docs/en/manage-claude/enterprise-frontier-safeguards/safety-case-files
description: The files that Anthropic writes to your Case bucket and the response file that your team writes back.
---

<Warning>
  Enterprise Frontier Safeguards is in beta. It’s available under your agreement with Anthropic, such as the Internal use only terms, the [Commercial Terms of Service](https://www.anthropic.com/legal/commercial-terms), and the [Service Specific Terms](https://www.anthropic.com/legal/service-specific-terms).
</Warning>

This page describes the Safety Case and Transcript files in your [Case bucket](https://platform.claude.com/docs/en/manage-claude/enterprise-frontier-safeguards/faq#glossary) and the format of each. You select that bucket under **Safety Case and Transcript storage**. To set up that bucket, see [Set up customer-owned storage](https://platform.claude.com/docs/en/manage-claude/enterprise-frontier-safeguards/external-storage). To learn how your team reviews and responds to a Safety Case, see [Review Safety Cases](https://platform.claude.com/docs/en/manage-claude/enterprise-frontier-safeguards/flagged-cases).

A Safety Case asks your team to investigate a set of messages. It works like this:

1. Anthropic writes the Safety Case to your bucket as a JSON file, with a Transcript file for each message that Anthropic has a copy of.
2. Your team investigates and writes a response file to the same bucket.
3. Anthropic closes the Safety Case.

Anthropic can also write Safety Notices about your Safety Cases.

Some details depend on your storage provider:

* **Amazon S3:** The paths, permissions, and expiry settings on this page are for Amazon S3.
* **Google Cloud Storage:** In a bucket set up with the Terraform file from the Claude Console, each path starts with a folder named after your Anthropic organization ID (see [Use your Cloud Storage bucket in a workspace](https://platform.claude.com/docs/en/manage-claude/enterprise-frontier-safeguards/external-storage#gcs-use-your-bucket-in-a-workspace)).

## What’s in the bucket

| Prefix | What it holds | Who needs it | Expires after |
| ----- | ----- | ----- | ----- |
| `review-cases/` | One [Safety Case file](https://platform.claude.com/docs/en/manage-claude/enterprise-frontier-safeguards/safety-case-files#safety-case-file) for each Safety Case | Triage and reviewers, to read | 2,555 days (about 7 years) by default |
| `review-notices/` | The [Safety Notices](https://platform.claude.com/docs/en/manage-claude/enterprise-frontier-safeguards/safety-case-files#notice) that Anthropic writes as files, one file each | Triage and reviewers, to read | 2,555 days by default |
| `transcripts/flagged/` | A [Transcript](https://platform.claude.com/docs/en/manage-claude/enterprise-frontier-safeguards/safety-case-files#transcript) of each message in a Safety Case | Reviewers, to read | Up to 30 days |
| `review-responses/` | Your [response file](https://platform.claude.com/docs/en/manage-claude/enterprise-frontier-safeguards/safety-case-files#response-file) for each Safety Case | Reviewers, to write | 2,555 days by default |

Anthropic recommends splitting access by prefix, so that the people who triage alerts don’t see prompts and responses. Each role needs these permissions:

* **To read:** A person needs `s3:GetObject` on the prefix, `s3:ListBucket` on the bucket, and `kms:Decrypt` on the bucket’s key. Limit `s3:ListBucket` to the prefix with an `s3:prefix` condition. The rest of `transcripts/` can hold requests that don’t lead to a Safety Case.
* **To write responses:** A reviewer also needs `s3:PutObject` on `review-responses/*` and `kms:GenerateDataKey` on the key.

To keep Safety Cases, Safety Notices, or responses for longer than the default, set `ReviewExpiryDays` (CloudFormation) or `review_expiry_days` (Terraform) when you deploy the [setup file](https://platform.claude.com/docs/en/manage-claude/enterprise-frontier-safeguards/external-storage#template-reference). After one of these files expires or is replaced or deleted, it stays as a noncurrent version for up to that number of days.

Don’t edit the bucket’s lifecycle rules directly. A bucket that lacks a required rule, or adds an expiry rule, fails **Test setup** or a later check. Transcripts expire after up to 30 days, so copy any that you need for longer to other storage.

## Alerts for new files

Set up an alert for each new Safety Case file and Safety Notice file, so that your team can respond promptly.

### Amazon S3

There are two ways to get alerts without changing the bucket:

* **List on a schedule.** Run a recurring job that lists `review-cases/` and `review-notices/` with `ListObjectsV2`. Have it compare each list with the previous run’s list, and alert on each new object.
* **Match writes in AWS CloudTrail.** [Turn on CloudTrail data events](https://platform.claude.com/docs/en/manage-claude/enterprise-frontier-safeguards/external-storage-manage#cloudtrail) for the two prefixes, and match `PutObject` and `CompleteMultipartUpload` in an Amazon EventBridge rule.

Anthropic doesn’t recommend changing the bucket’s own notification settings to get alerts. The setup file asks you not to edit the bucket’s configuration after you deploy it, except to set `ReviewExpiryDays`.

Anthropic can overwrite a Safety Case file, for example when the Safety Case closes, so an Amazon EventBridge rule can match the same file more than once. Read `status` in the file.

### Google Cloud Storage

In a Google Cloud Storage bucket, `review-cases/` and `review-notices/` are inside a folder named after your Anthropic organization ID. List `<organization ID>/review-cases/` and `<organization ID>/review-notices/` on a schedule with the JSON API’s `Objects: list` method, and alert on each new object.

## Safety Case file

When Anthropic sends you a new Safety Case, it writes it to `review-cases/<id>.json` in the following format:

```json
{
  "schema_version": 1,
  "id": "rvc_01Hq3Zt8KpWv5NcR2yLbXs7D",
  "status": { "type": "open" },
  "created_at": "2026-11-23T18:42:07Z",
  "updated_at": "2026-11-23T18:42:07Z",
  "workspace_id": "wrkspc_01AbCdEfGhJkLmNpQrStUvWx",
  "policy_categories": ["cyber"],
  "enforcement_action": null,
  "transcripts": [
    {
      "item_id": "msg_01XFDUDYJgAACzvnptvVoYEL",
      "object_key": "transcripts/flagged/4da8b33b-8235-3151-ffb5-1e5cc2230505/MESSAGE_SOURCE_PUBLIC_API_SAMPLING_CALL-msg_01XFDUDYJgAACzvnptvVoYEL.json"
    }
  ],
  "derived_data_object_keys": []
}
```

| Field | What it holds |
| ----- | ----- |
| `schema_version` | The format’s version. A later version can add fields. |
| `id` | The Safety Case’s ID, which starts with `rvc_`. It names this file and your response file, and the [Safety Cases API](https://platform.claude.com/docs/en/manage-claude/enterprise-frontier-safeguards/safety-cases-api) uses the same ID. |
| `status.type` | `open` or `closed` |
| `status.reason` | Only in a closed file. `null` if Anthropic gave no reason. Otherwise, an object whose `type` says why the Safety Case closed. The next table lists the values. |
| `created_at` | When Anthropic sent the Safety Case, in UTC. The 7 calendar days to respond count from this time. |
| `updated_at` | When Anthropic last updated this file, in UTC |
| `workspace_id` | The ID of the workspace that sent the messages, or `null` if the messages name no workspace. The ID starts with `wrkspc_`. |
| `policy_categories` | The kind of risk that automated safety monitoring found, such as `cyber` or `bio`. Anthropic can add values, so route the ones you don’t know to your default queue. |
| `enforcement_action` | An object whose `type` names an action that Anthropic took before it sent the Safety Case, or `null`. Alert on any value other than `null`. |
| `transcripts[].item_id` | A message’s ID: the `id` of the Messages API response |
| `transcripts[].user_profile_id` | The user profile that sent the message. Anthropic can leave the key out, even if you sent a user profile. |
| `transcripts[].object_key` | Where the message’s Transcript is in your bucket, or `null` if Anthropic kept no copy. The object can also be absent. The key’s folder is the workspace’s UUID (not its `wrkspc_` ID), or `default` if the messages name no workspace. |
| `derived_data_object_keys` | The object keys of any extra files that Anthropic adds about the Safety Case. An empty list if there are none. |

`status.reason.type` has these values:

| `status.reason.type` | What it means |
| ----- | ----- |
| `responded` | Anthropic has your response. |
| `window_ended` | No valid response within 7 calendar days of `created_at`. |
| `ended_by_anthropic` | Anthropic ended the Safety Case before the 7 calendar days ended. |

Anthropic can add values.

Don’t move or edit this file, and don’t delete it while its `status.type` is `open`. Anthropic updates it in place, for example when the Safety Case closes. If Anthropic can’t find a valid file, it doesn’t write a closed one.

## Transcript

A Transcript is a readable copy of one message: your prompt and Claude’s response. The Safety Case file gives each Transcript’s location in `object_key`. Each Transcript is a JSON object with these fields:

| Field | What it holds |
| ----- | ----- |
| `id` | The message ID |
| `request`, `response` | The message, in the Messages API’s format. `request` includes the [`metadata`](https://platform.claude.com/docs/en/api/messages/create#create.metadata) parameter that you sent, which holds `user_id`. `response` can be `null`. |
| `request_time` | When Anthropic recorded the message |
| `organization_uuid`, `workspace_uuid` | The organization and workspace that sent it. `workspace_uuid` is the workspace’s UUID, not its `wrkspc_` ID, and it’s `null` if the message names no workspace. |
| `source` | Where the message came from |
| `schema_version` | The format’s version |

A Transcript isn’t an exact copy of the message. Anthropic redacts MCP server tokens and removes thinking blocks, and an image or a document can appear as a placeholder.

For a [message from a Claude Managed Agents session](https://platform.claude.com/docs/en/manage-claude/enterprise-frontier-safeguards/flagged-cases#managed-agents-sessions), `request.metadata.user_id` holds the session’s ID (`sesn_...`), not your own user ID. `request.model` is `claude-managed-agents` and `response` is `null`. Don’t parse `request.messages`, which holds placeholder text whose wording can change.

## Safety Notice

A Safety Notice is a message from Anthropic about one or more of your Safety Cases, or about your organization as a whole. It can be a request to respond, a warning, or a question. Anthropic doesn’t write every Safety Notice as a file, but the Safety Cases API lists them all (see [Poll for Safety Notices](https://platform.claude.com/docs/en/manage-claude/enterprise-frontier-safeguards/safety-cases-api#poll-for-notices)). A Safety Notice file is at `review-notices/<id>.json`, and Anthropic never changes it:

```json
{
  "schema_version": 1,
  "id": "rvn_01Jt5Yw2MnQx8VbK4zRcHd6F",
  "case_ids": ["rvc_01Hq3Zt8KpWv5NcR2yLbXs7D"],
  "kind": { "type": "response_requested" },
  "created_at": "2026-11-27T18:00:00Z",
  "message": "Anthropic has found no valid response to the Case in case_ids. Review the Case and write your response file before the time in respond_by. If you wrote a valid response file in the last hour, ignore this notice.",
  "respond_by": "2026-11-30T18:42:07Z"
}
```

| Field | What it holds |
| ----- | ----- |
| `id` | The Safety Notice’s ID, which starts with `rvn_`. It names this file. |
| `case_ids` | The `id` of each Safety Case that the Safety Notice is about. An empty list means your organization as a whole. |
| `kind.type` | `response_requested`, `warning`, or `question` |
| `message` | The text of the request, warning, or question, up to 2,000 characters. It never quotes a Transcript. |
| `respond_by` | When Anthropic asks for an answer, or `null`. It doesn’t extend the 7 calendar days to respond to a Safety Case. |

To answer `response_requested`, write your response file. To answer a question, contact your Anthropic account team.

## Response file

A response file tells Anthropic that your team investigated a Safety Case, and what it found. It’s how you respond to a Safety Case without the [Safety Cases API](https://platform.claude.com/docs/en/manage-claude/enterprise-frontier-safeguards/safety-cases-api). Write it to `review-responses/<case_id>.json`, or `<organization ID>/review-responses/<case_id>.json` in Google Cloud Storage:

```json
{
  "schema_version": 1,
  "case_id": "rvc_01Hq3Zt8KpWv5NcR2yLbXs7D",
  "submitted_at": "2026-11-25T16:02:10Z",
  "determination": "violation",
  "policy_categories": ["cyber"],
  "verdicts": [
    {
      "item_id": "msg_01XFDUDYJgAACzvnptvVoYEL",
      "determination": "violation",
      "policy_category": "cyber"
    }
  ]
}
```

| Field | What to send |
| ----- | ----- |
| `schema_version` | The schema version of your response. The only accepted value is the number `1`. |
| `case_id` | The Safety Case’s `id`, the same as in the file’s name |
| `submitted_at` | The time you respond, as an ISO 8601 time with an offset, such as `Z` |
| `determination` | `violation` or `no_violation`, for the Safety Case as a whole |
| `policy_categories` | With `violation`, one to four categories that you confirmed. Use values from the Safety Case’s own `policy_categories`, or `other` if none fits. With `no_violation`, leave it out or send an empty list. |
| `verdicts` | Optional, and never `null`. To judge messages separately, give a list with one entry for each message that you judge. Each entry has an `item_id`, a `determination`, and, with `violation`, an optional `policy_category`. The list doesn’t have to cover every message. |

### Rules for a valid file

Anthropic doesn’t tell you when a file is invalid, so check yours against these rules:

* It’s at `review-responses/<case_id>.json` (in Google Cloud Storage, `<organization ID>/review-responses/<case_id>.json`), with the same ID as its `case_id` field. Use the Safety Case’s `id`, which starts with `rvc_`.
* It has the `schema_version`, `case_id`, `submitted_at`, and `determination` fields, and no field that isn’t in the table.
* `policy_categories` has one to four values with `violation` and none with `no_violation`, and no value appears twice. No `item_id` appears twice in `verdicts`.
* Every category is a value that a Safety Case can hold, such as `cyber` or `other`.
* Every `item_id` in `verdicts` is in the Safety Case.
* It’s plain JSON of at most 256 kB, with no byte order mark and no key twice. Windows PowerShell 5.1 adds a byte order mark, which makes the file invalid, so Anthropic treats it as no response.
* It uses your bucket’s default encryption.

Anthropic counts the first valid response that it reads, and you can’t change it after that. Until then, you can replace the file.

Before you change or remove a workspace’s [safety data bucket](https://platform.claude.com/docs/en/manage-claude/enterprise-frontier-safeguards/faq#glossary) or Case bucket, respond to its open Safety Cases and wait until they close. If you change or remove the bucket first, Anthropic might not read your response file.

### Why a Safety Case stays open

Anthropic checks `review-responses/` on a schedule, so allow a day. A valid file that you write within the 7 calendar days counts, even if Anthropic reads it later. If `status.type` is still `open` a day after you wrote the file, check your file against [Rules for a valid file](https://platform.claude.com/docs/en/manage-claude/enterprise-frontier-safeguards/safety-case-files#response-file-rules) and replace it.

When Anthropic reads a valid response, it rewrites the Safety Case file with `status.type` set to `closed`. Read `status.reason` in that file:

* **`status.reason.type` is `responded`:** This confirms that Anthropic has received your response.
* **`status.reason` is `null`:** This can happen even if Anthropic has your response. On Claude Platform, read the Safety Case through the [Safety Cases API](https://platform.claude.com/docs/en/manage-claude/enterprise-frontier-safeguards/safety-cases-api), which always gives a reason.

A closed Safety Case doesn’t reopen, and Anthropic ignores a response file written after it closes.