---
title: Safety Cases API
url: https://platform.claude.com/docs/en/manage-claude/enterprise-frontier-safeguards/safety-cases-api
description: List, read, and respond to Safety Cases over HTTP with the Compliance API.
featureMetadata:
  status: beta
  supportedModels:
    - claude-fable-5-2
    - claude-mythos-5-2
    - claude-fable-5-1
    - claude-mythos-5-1
    - claude-fable-5
    - claude-mythos-5
    - claude-mythos-preview
    - claude-opus-5-6
    - claude-opus-5-5
    - claude-opus-5
    - claude-sonnet-5-6
    - claude-sonnet-5-5
    - claude-sonnet-5
    - claude-haiku-5-5
    - claude-haiku-4-5-20251001
    - claude-opus-4-8
    - claude-opus-4-7
    - claude-opus-4-6
    - claude-sonnet-4-6
    - claude-opus-4-5-20251101
  supportedPlatforms:
    Claude API: beta
    Claude Platform on AWS: beta
    Claude Models on Google Cloud (Anthropic managed): beta
---

Suppose Anthropic sends you a Safety Case, and your team has 7 calendar days to notice it, investigate, and respond. With the Safety Cases API, your own tools can find each new Safety Case, read its flagged messages, and send your team’s response.

The API is in beta and is part of the [Compliance API](https://platform.claude.com/docs/en/manage-claude/compliance-api). To learn which Safety Cases you get and how your team reviews them, see [Review Safety Cases](https://platform.claude.com/docs/en/manage-claude/enterprise-frontier-safeguards/flagged-cases).

<Warning>
  Enterprise Frontier Safeguards is in beta. It’s available under your agreement with Anthropic, such as the Internal use only terms, the [Commercial Terms of Service](https://www.anthropic.com/legal/commercial-terms), and the [Service Specific Terms](https://www.anthropic.com/legal/service-specific-terms).
</Warning>

## Get access

To get access to the Safety Cases API:

<Where cloud="claude" label="Claude Platform">

1. **Turn on the Compliance API.** If it’s off, see [Set up the Compliance API](https://platform.claude.com/docs/en/manage-claude/compliance-api-access#set-up-the-compliance-api).
2. **Create a Console Admin API key.** While the Safety Cases API is available to your organization, every such key that you create gets access to it. For that reason, limit who can create and hold these keys. As an organization admin, follow [Create a key for a Claude Console organization](https://platform.claude.com/docs/en/manage-claude/admin-api-keys#create-a-key-for-a-claude-console-organization). There are no scopes to select.

A key gets this access only if you create it while the API is available to your organization. An earlier key never gains it, and a test organization’s keys don’t get it.

To test the key, set `ANTHROPIC_ADMIN_KEY` to it and [list your Safety Cases](https://platform.claude.com/docs/en/manage-claude/enterprise-frontier-safeguards/safety-cases-api#poll):

| Response | What it means and what to do |
| ----- | ----- |
| 200, even with an empty list | Your key can list Safety Cases. |
| 401, 403, or 404 | Your key can’t list Safety Cases. Check that you sent the whole key, then create another Console Admin API key and try again. |
| 403 or 404 with the new key | The API isn’t available to your organization. |
| 403, after your organization joins a parent organization | Keys that you created before then lose access. Create another Console Admin API key. |

Delete any Console Admin API keys that you don’t need.

The key reaches only its own organization’s Safety Cases, even under a parent organization. It also does [everything else that a Console Admin API key does](https://platform.claude.com/docs/en/manage-claude/admin-api-keys#what-a-console-admin-api-key-works-with), such as managing workspaces. It gets these scopes automatically:

| Scope | What it allows |
| ----- | ----- |
| `read:compliance_review_cases` | List and read Safety Cases and Safety Notices, which never hold a message’s prompt or response. |
| `write:compliance_review_cases` | Respond to a Safety Case. |

To [read a flagged message](https://platform.claude.com/docs/en/manage-claude/enterprise-frontier-safeguards/safety-cases-api#read-a-message), get an access token.

Some other keys can read Safety Cases, Safety Notices, or flagged messages:

* **Safety Cases and Safety Notices:** Where the API is available, keys with [`read:org_audit`](https://platform.claude.com/docs/en/manage-claude/enterprise-admin-api-key-scopes#across-several-apis) can read only their own organization’s Safety Cases and Safety Notices. They can do this only if that organization has a parent organization.
* **Flagged messages:** In some organizations, keys with `read:org_audit` can also read the flagged messages, and so can keys with `read:compliance_user_data`. Some of these keys reach the flagged messages of every organization under their parent organization.

</Where>

<Where cloud="aws" label="Claude Platform on AWS">

1. **Turn on the Compliance API.** If it’s off, see [Set up the Compliance API](https://platform.claude.com/docs/en/manage-claude/compliance-api-access#set-up-the-compliance-api).
2. **Allow the IAM actions.** The calling IAM principal needs the [IAM actions for Safety Cases](https://platform.claude.com/docs/en/api/claude-platform-on-aws-iam-actions#safety-cases) and the [two AWS STS actions](https://platform.claude.com/docs/en/build-with-claude/claude-platform-on-aws#iam-policies) that every caller needs. The Safety Case actions cover every workspace, so limit who gets them.
3. **Choose a base URL.** Use any region’s [base URL](https://platform.claude.com/docs/en/build-with-claude/claude-platform-on-aws#making-requests), because each one returns the Safety Cases of every region.
4. **Authenticate with your [AWS credentials](https://platform.claude.com/docs/en/build-with-claude/claude-platform-on-aws#authentication).** You don’t need the `anthropic-workspace-id` header.
5. **Adapt the samples.** This page’s samples send Claude API credentials to `https://api.anthropic.com`. Use your own credentials and base URL in each one, as the samples in [Making requests on Claude Platform on AWS](https://platform.claude.com/docs/en/build-with-claude/claude-platform-on-aws#making-requests) do.

To test your access, [list your Safety Cases](https://platform.claude.com/docs/en/manage-claude/enterprise-frontier-safeguards/safety-cases-api#poll). A 200 response means that you can list them, even if the list is empty.

</Where>

<Where cloud="gcp" label="Claude Models on Google Cloud (Anthropic managed)">

1. **Turn on the Compliance API.** If it’s off, see [Set up the Compliance API](https://platform.claude.com/docs/en/manage-claude/compliance-api-access#set-up-the-compliance-api).
2. **Grant the IAM permissions.** The caller needs the [permissions for Safety Cases](https://platform.claude.com/docs/en/api/claude-models-on-google-cloud-anthropic-managed-iam-permissions#compliance), which `roles/claude.admin` includes. The permissions cover every workspace, so limit who gets them.
3. **Use the [base URL without the workspace](https://platform.claude.com/docs/en/build-with-claude/claude-models-on-google-cloud/anthropic-managed#making-requests).** Append the API’s path to it, such as `/v1/compliance/review/cases`.
4. **Authenticate with your [Google Cloud credentials](https://platform.claude.com/docs/en/build-with-claude/claude-models-on-google-cloud/anthropic-managed#authentication).**
5. **Adapt the samples.** This page’s samples send Claude API credentials to `https://api.anthropic.com`. Use your own credentials and base URL in each one, as the samples in [Making requests on Claude Models on Google Cloud (Anthropic managed)](https://platform.claude.com/docs/en/build-with-claude/claude-models-on-google-cloud/anthropic-managed#making-requests) do.

To test your access, [list your Safety Cases](https://platform.claude.com/docs/en/manage-claude/enterprise-frontier-safeguards/safety-cases-api#poll). A 200 response means that you can list them, even if the list is empty.

</Where>

Send the [`anthropic-version`](https://platform.claude.com/docs/en/api/versioning) header on every request. If a request fails, see [Safety Cases API troubleshooting](https://platform.claude.com/docs/en/manage-claude/enterprise-frontier-safeguards/safety-cases-api-troubleshooting).

## Poll for Safety Cases

Check the Safety Cases API regularly for new Safety Cases, so that you can respond promptly.

On your first run, leave `updated_at[gte]` out. Then, store the largest `updated_at` you have read, and send it as `updated_at[gte]` on the next run:

<CodeGroup>
  ```bash cURL
  curl --fail-with-body -sS -G \
    "https://api.anthropic.com/v1/compliance/review/cases" \
    --data-urlencode "updated_at[gte]=2026-11-23T18:15:34Z" \
    -d "order_by=updated_at" \
    -d "order=asc" \
    -d "limit=100" \
    -H "x-api-key: $ANTHROPIC_ADMIN_KEY" \
    -H "anthropic-version: 2026-10-21"
  ```

  ```bash CLI
  # Fetches more pages as needed, so `--limit` sets the page size, not the total.
  ANTHROPIC_API_KEY="$ANTHROPIC_ADMIN_KEY" ant beta:compliance:review:cases list \
    --updated-at-gte 2026-11-23T18:15:34Z \
    --order-by updated_at \
    --order asc \
    --limit 100
  ```

  ```python Python
  client = anthropic.Anthropic(api_key=os.environ["ANTHROPIC_ADMIN_KEY"])

  cases = client.beta.compliance.review.cases.list(
      updated_at_gte="2026-11-23T18:15:34Z",
      order_by="updated_at",
      order="asc",
      limit=100,
  )

  # Automatically fetches more pages as needed, so `limit` sets the page size, not the total.
  for case in cases:
      print(case.id, case.status.type, case.updated_at)
  ```

  ```typescript TypeScript
  const client = new Anthropic({ apiKey: process.env.ANTHROPIC_ADMIN_KEY });

  const cases = await client.beta.compliance.review.cases.list({
    "updated_at[gte]": "2026-11-23T18:15:34Z",
    order_by: "updated_at",
    order: "asc",
    limit: 100
  });

  // Automatically fetches more pages as needed, so `limit` sets the page size, not the total.
  for await (const reviewCase of cases) {
    console.log(reviewCase.id, reviewCase.status.type, reviewCase.updated_at);
  }
  ```

  ```csharp C#
  using Anthropic.Models.Beta.Compliance.Review;
  using Anthropic.Models.Beta.Compliance.Review.Cases;

  AnthropicClient client = new() { ApiKey = Environment.GetEnvironmentVariable("ANTHROPIC_ADMIN_KEY") };

  var page = await client.Beta.Compliance.Review.Cases.List(
      new()
      {
          UpdatedAtGte = DateTimeOffset.Parse("2026-11-23T18:15:34Z"),
          OrderBy = BetaComplianceReviewCaseOrderBy.UpdatedAt,
          Order = BetaComplianceReviewOrder.Asc,
          Limit = 100,
      }
  );

  // Automatically fetches more pages as needed, so `limit` sets the page size, not the total.
  await foreach (var reviewCase in page.Paginate())
  {
      Console.WriteLine($"{reviewCase.ID} {reviewCase.Status.Type.Raw()} {reviewCase.UpdatedAt}");
  }
  ```

  ```go Go
  client := anthropic.NewClient(option.WithAPIKey(os.Getenv("ANTHROPIC_ADMIN_KEY")))

  cases := client.Beta.Compliance.Review.Cases.ListAutoPaging(
  	context.Background(),
  	anthropic.BetaComplianceReviewCaseListParams{
  		UpdatedAtGte: anthropic.Time(time.Date(2026, time.November, 23, 18, 15, 34, 0, time.UTC)),
  		OrderBy:      anthropic.BetaComplianceReviewCaseOrderByUpdatedAt,
  		Order:        anthropic.BetaComplianceReviewOrderAsc,
  		Limit:        anthropic.Int(100),
  	},
  )

  // Automatically fetches more pages as needed, so `limit` sets the page size, not the total.
  for cases.Next() {
  	reviewCase := cases.Current()
  	fmt.Println(reviewCase.ID, reviewCase.Status.Type, reviewCase.UpdatedAt)
  }
  if err := cases.Err(); err != nil {
  	log.Fatal(err)
  }
  ```

  ```java Java
  import com.anthropic.models.beta.compliance.review.BetaComplianceReviewOrder;
  import com.anthropic.models.beta.compliance.review.cases.BetaComplianceReviewCaseOrderBy;
  import com.anthropic.models.beta.compliance.review.cases.CaseListParams;
  import java.time.OffsetDateTime;

  void main() {
      AnthropicClient client = AnthropicOkHttpClient.builder()
          .apiKey(System.getenv("ANTHROPIC_ADMIN_KEY"))
          .build();

      var params = CaseListParams.builder()
          .updatedAtGte(OffsetDateTime.parse("2026-11-23T18:15:34Z"))
          .orderBy(BetaComplianceReviewCaseOrderBy.UPDATED_AT)
          .order(BetaComplianceReviewOrder.ASC)
          .limit(100)
          .build();
      var cases = client.beta().compliance().review().cases().list(params);

      // Automatically fetches more pages as needed, so `limit` sets the page size, not the total.
      for (var reviewCase : cases.autoPager()) {
          IO.println(reviewCase.id() + " " + reviewCase.status().type() + " " + reviewCase.updatedAt());
      }
  }
  ```

  ```php PHP
  $client = new Client(apiKey: getenv('ANTHROPIC_ADMIN_KEY') ?: null);

  $cases = $client->beta->compliance->review->cases->list(
      updatedAtGte: new \DateTimeImmutable('2026-11-23T18:15:34Z'),
      orderBy: 'updated_at',
      order: 'asc',
      limit: 100,
  );

  // Automatically fetches more pages as needed, so `limit` sets the page size, not the total.
  foreach ($cases->pagingEachItem() as $case) {
      echo $case->id, ' ', $case->status->type, ' ', $case->updatedAt->format(\DateTimeInterface::ATOM), PHP_EOL;
  }
  ```

  ```ruby Ruby
  client = Anthropic::Client.new(api_key: ENV.fetch("ANTHROPIC_ADMIN_KEY"))

  cases = client.beta.compliance.review.cases.list(
    updated_at_gte: Time.utc(2026, 11, 23, 18, 15, 34),
    order_by: :updated_at,
    order: :asc,
    limit: 100
  )

  # Automatically fetches more pages as needed, so `limit` sets the page size, not the total.
  cases.auto_paging_each do |review_case|
    puts "#{review_case.id} #{review_case.status.type} #{review_case.updated_at}"
  end
  ```

  ```rust Rust
  // cargo add anthropic --features admin
  use anthropic::{
      ClientBuilder, Timestamp,
      types::beta::compliance::review::{
          BetaComplianceReviewOrder,
          cases::{BetaComplianceReviewCaseOrderBy, CaseListParams},
      },
  };

  #[tokio::main]
  async fn main() -> anyhow::Result<()> {
      let admin_key = std::env::var("ANTHROPIC_ADMIN_KEY")?;
      let client = ClientBuilder::from_env().api_key(admin_key).build()?;

      let review = client.beta().compliance().review();
      let params = CaseListParams::new()
          .updated_at_gte("2026-11-23T18:15:34Z".parse::<Timestamp>()?)
          .order_by(BetaComplianceReviewCaseOrderBy::UpdatedAt)
          .order(BetaComplianceReviewOrder::Asc)
          .limit(100);

      // Automatically fetches more pages as needed, so `limit` sets the page size, not the total.
      let mut cases = review.cases().list(params).auto_pager();
      while let Some(case) = cases.try_next().await? {
          println!("{} {} {}", case.id, case.status.kind(), case.updated_at);
      }
      Ok(())
  }
  ```
</CodeGroup>

```json Response
{
  "data": [
    {
      "type": "compliance_review_case",
      "id": "rvc_01Hq3Zt8KpWv5NcR2yLbXs7D",
      "organization_id": "abcdef01-2345-6789-abcd-ef0123456789",
      "status": { "type": "open" },
      "created_at": "2026-11-23T18:42:07.106255Z",
      "updated_at": "2026-11-23T18:42:07.106255Z",
      "workspace_id": "wrkspc_01AbCdEfGhJkLmNpQrStUvWx",
      "policy_categories": ["cyber"],
      "enforcement_action": null,
      "transcripts": [
        {
          "item_id": "msg_01XFDUDYJgAACzvnptvVoYEL",
          "user_profile_id": null
        }
      ]
    }
  ],
  "next_page": null
}
```

This request returns Safety Cases that opened, closed, or got a Safety Notice since that time. To read one Safety Case, send `GET /v1/compliance/review/cases/{case_id}`.

Follow these recommendations when you build a polling job:

* **Read every page.** To read the next page, send `next_page` as `page` until the request returns `next_page` as `null`. A page can be short or empty while `next_page` is set.
* **Don’t keep `next_page` between runs.** It works only within one list result, and the API refuses it with a 400 error if the filters or the order differ.
* **Update your copy of each Safety Case by `id`.** The API also returns Safety Cases slightly older than the time you send, and returns one again when it closes or gets a Safety Notice.
* **Filter on `updated_at`, not `created_at`.** A filter on `created_at` misses a Safety Case that closes or gets a Safety Notice after you first read it, and it can miss a new one.

A closed Safety Case has `status.type` set to `closed`, and `status.reason.type` says why:

| `status.reason.type` | What it means |
| ----- | ----- |
| `responded` | Anthropic has your response. |
| `window_ended` | Anthropic got no valid response within 7 calendar days of `created_at`. |
| `ended_by_anthropic` | Anthropic ended the Safety Case before that. |

Anthropic can add fields, `policy_categories` values, `enforcement_action` types, and close reasons, so accept the ones you don’t know.

### Poll for Safety Notices

A Safety Notice is a message from Anthropic about one or more of your Safety Cases or about your organization as a whole. It can ask for an answer by a set time. Its `kind.type` says what kind it is:

| `kind.type` | What it is |
| ----- | ----- |
| `response_requested` | A request to respond. To answer, [respond to the Safety Case](https://platform.claude.com/docs/en/manage-claude/enterprise-frontier-safeguards/safety-cases-api#respond). |
| `warning` | A warning. |
| `question` | A question. To answer, contact your Anthropic account team. |

Anthropic can add other kinds, so accept the ones you don’t know. Don’t rely on a Safety Notice to remind you of an open Safety Case: one with no file in your Case bucket gets no automatic reminder.

To read Safety Notices, poll `GET /v1/compliance/review/notices`:

* **Send `created_at[gte]` and `order=asc`,** and store the largest `created_at` you have read. Safety Notices have no `updated_at` or `order_by`, and they never change.
* **Read every page,** as you do for Safety Cases.
* **Match Safety Notices by `id`,** because results can repeat.

A list of Safety Notices looks like this:

```json Response
{
  "data": [
    {
      "type": "compliance_review_notice",
      "id": "rvn_01Jt5Yw2MnQx8VbK4zRcHd6F",
      "organization_id": "abcdef01-2345-6789-abcd-ef0123456789",
      "case_ids": ["rvc_01Hq3Zt8KpWv5NcR2yLbXs7D"],
      "kind": { "type": "response_requested" },
      "created_at": "2026-11-27T18:00:00Z",
      "message": "Anthropic has found no valid response to the Case in case_ids. Review the Case and write your response file before the time in respond_by. If you wrote a valid response file in the last hour, ignore this notice.",
      "respond_by": "2026-11-30T18:42:07Z"
    }
  ],
  "next_page": null
}
```

`respond_by` is `null` if the Safety Notice has no deadline. A [Safety Notice file](https://platform.claude.com/docs/en/manage-claude/enterprise-frontier-safeguards/safety-case-files#notice) has the same fields, without `type` and `organization_id`, and with `schema_version`.

### How the fields differ from the file

Anthropic can also write Safety Cases to a bucket in your own cloud account, as [Safety Case files](https://platform.claude.com/docs/en/manage-claude/enterprise-frontier-safeguards/safety-case-files). The files are another way to read and respond to Safety Cases. The files use the API’s field names, with these differences:

| In the API | In the [Safety Case file](https://platform.claude.com/docs/en/manage-claude/enterprise-frontier-safeguards/safety-case-files#safety-case-file) |
| ----- | ----- |
| `type`, `organization_id` | Not in the file |
| `transcripts[].user_profile_id` is `null` if there’s none or if the message is more than 28 days old | The key is left out if there’s none |
| Not in the API | `schema_version`, `transcripts[].object_key`, `derived_data_object_keys` |
| A closed Safety Case always has a `status.reason` | `status.reason` can be `null` |
| `updated_at` also changes when a Safety Notice names the Safety Case | `updated_at` changes only when Anthropic writes the file |
| Times with fractions of a second | Times in whole seconds. `created_at` can be slightly earlier. |

## Read a message

To investigate a Safety Case, read the flagged messages that it lists in `transcripts`.

Messages expire, so read and save each one as soon as the Safety Case arrives. A read returns the message’s expiry time in `content_expires_at`. That time is at most 28 days after the message’s own `created_at`, and an open Safety Case doesn’t extend it. A message can stop being readable before that time.

<Where cloud="claude" label="Claude Platform">

To read a message, get an access token with the `flagged_messages:read` scope. You need the [admin role](https://platform.claude.com/docs/en/manage-claude/admin-api#organization-roles-and-permissions) in your Claude Console organization. Get the token in one of these ways:

* **CLI sign-in on your own computer:** Signing in makes `flagged-messages` the [active profile](https://platform.claude.com/docs/en/cli-sdks-libraries/cli/authentication#interactive-login) for every client on your computer. Its token only reads flagged messages, so other requests that use it fail. To sign in, run `ant auth login --profile flagged-messages --scope flagged_messages:read`.
* **Workload Identity Federation for a workload:** In the Claude Console, [create a federation rule](https://platform.claude.com/docs/en/manage-claude/workload-identity-federation#set-up-federation) with that scope. Match the rule to one exact workload identity. The rule’s service account also needs the admin role.

The token covers every workspace in its organization, even if you got it for one workspace.

The CLI and the SDK get the token from your sign-in or your federation settings. Unset `ANTHROPIC_API_KEY`, `ANTHROPIC_AUTH_TOKEN`, and any other variable that [overrides the token](https://platform.claude.com/docs/en/manage-claude/wif-reference#credential-precedence).

</Where>

To read a message, send its `item_id`:

<CodeGroup>
  <CodeGroupItem>
    On the Claude API, this request sends the token from [CLI sign-in](https://platform.claude.com/docs/en/manage-claude/enterprise-frontier-safeguards/safety-cases-api#read-a-message). A workload sends its [federation token](https://platform.claude.com/docs/en/manage-claude/workload-identity-federation#authenticate-from-your-workload) after `Bearer` instead. On a cloud platform, send that platform’s credentials.

    ```bash cURL
    curl --fail-with-body -sS \
      "https://api.anthropic.com/v1/compliance/review/items/msg_01XFDUDYJgAACzvnptvVoYEL" \
      -H "Authorization: Bearer $(ant auth print-credentials --access-token)" \
      -H "anthropic-version: 2026-10-21"
    ```
  </CodeGroupItem>

  ```bash CLI
  ant beta:compliance:review:items retrieve --item-id msg_01XFDUDYJgAACzvnptvVoYEL
  ```

  ```python Python
  client = anthropic.Anthropic()

  item = client.beta.compliance.review.items.retrieve("msg_01XFDUDYJgAACzvnptvVoYEL")

  print(item.to_json())
  ```

  ```typescript TypeScript
  const client = new Anthropic();

  const item = await client.beta.compliance.review.items.retrieve(
    "msg_01XFDUDYJgAACzvnptvVoYEL"
  );

  console.log(JSON.stringify(item, null, 2));
  ```

  ```csharp C#
  AnthropicClient client = new();

  var item = await client.Beta.Compliance.Review.Items.Retrieve("msg_01XFDUDYJgAACzvnptvVoYEL");

  Console.WriteLine(item);
  ```

  ```go Go
  client := anthropic.NewClient()

  item, err := client.Beta.Compliance.Review.Items.Get(
  	context.Background(),
  	"msg_01XFDUDYJgAACzvnptvVoYEL",
  	anthropic.BetaComplianceReviewItemGetParams{},
  )
  if err != nil {
  	log.Fatal(err)
  }

  fmt.Println(item.RawJSON())
  ```

  ```java Java
  AnthropicClient client = AnthropicOkHttpClient.fromEnv();

  var item = client.beta().compliance().review().items().retrieve("msg_01XFDUDYJgAACzvnptvVoYEL");

  IO.println(item);
  ```

  ```php PHP
  $client = new Client();

  $item = $client->beta->compliance->review->items->retrieve('msg_01XFDUDYJgAACzvnptvVoYEL');

  echo json_encode($item, JSON_PRETTY_PRINT), PHP_EOL;
  ```

  ```ruby Ruby
  client = Anthropic::Client.new

  item = client.beta.compliance.review.items.retrieve("msg_01XFDUDYJgAACzvnptvVoYEL")

  puts item.to_json
  ```

  ```rust Rust
  #[tokio::main]
  async fn main() -> anyhow::Result<()> {
      let client = Client::from_env()?;

      let items = client.beta().compliance().review().items();
      let item = items.retrieve("msg_01XFDUDYJgAACzvnptvVoYEL").await?;

      println!("{}", serde_json::to_string_pretty(&item)?);
      Ok(())
  }
  ```
</CodeGroup>

The response holds the message and the sender that Anthropic recorded:

```json Response
{
  "type": "compliance_review_item",
  "item_id": "msg_01XFDUDYJgAACzvnptvVoYEL",
  "organization_id": "abcdef01-2345-6789-abcd-ef0123456789",
  "created_at": "2026-11-23T17:58:12.482913Z",
  "content_expires_at": "2026-12-21T17:58:12.482913Z",
  "workspace_id": "wrkspc_01AbCdEfGhJkLmNpQrStUvWx",
  "actor": {
    "type": "user_actor",
    "user_id": "user_01JkWm4Rt7YpXc2NvBq9sZdH",
    "email_address": "user@example.com"
  },
  "user_profile_id": null,
  "read_reason": { "type": "safeguards_review" },
  "details": {
    "type": "message",
    "message_id": "msg_01XFDUDYJgAACzvnptvVoYEL",
    "model": "claude-opus-5-6",
    "content": {
      "type": "create_message",
      "request": {
        "model": "claude-opus-5-6",
        "max_tokens": 1024,
        "messages": [{ "role": "user", "content": "Hello, Claude" }]
      },
      "response": {
        "id": "msg_01XFDUDYJgAACzvnptvVoYEL",
        "type": "message",
        "role": "assistant",
        "content": [{ "type": "text", "text": "Hello! How can I help you today?" }]
      }
    },
    "content_unavailable_reason": null
  }
}
```

`details.content` holds the stored request and response. Its `response` is `null` if no response was stored. The content isn’t an exact copy, because Anthropic makes these changes:

* Cuts some URLs to their host
* Redacts MCP server tokens
* Removes thinking blocks
* Can replace an image or a document with resized images or a placeholder

Anthropic can add other `actor`, `read_reason`, and `content_unavailable_reason` types, so accept the ones you don’t know. If a read returns an error or no content, see [Safety Cases API troubleshooting](https://platform.claude.com/docs/en/manage-claude/enterprise-frontier-safeguards/safety-cases-api-troubleshooting).

<Where cloud="claude" label="Claude Platform">

For a message from a session on Anthropic’s Claude Managed Agents service, read the session’s ID from `details.content` as you would from a [Transcript file](https://platform.claude.com/docs/en/manage-claude/enterprise-frontier-safeguards/safety-case-files#transcript).

Some of those sessions’ flagged messages return a 404 error. For those, get the session’s ID from the [Transcript file](https://platform.claude.com/docs/en/manage-claude/enterprise-frontier-safeguards/safety-case-files#transcript) in the workspace’s Case bucket.

When you finish with CLI sign-in, run `ant auth logout --profile flagged-messages` and [switch back to your previous CLI profile](https://platform.claude.com/docs/en/cli-sdks-libraries/cli/authentication#switch-between-workspaces). If you have no other profile, run `ant auth logout --all` instead.

</Where>

### Identify the sender

Anthropic records at most one sender for each message, in `actor`. If Anthropic recorded no sender, `actor` is `null`.

<Where cloud="claude" label="Claude Platform">

The type of `actor` depends on the sender:

| Sender | `actor` |
| ----- | ----- |
| A [personal key](https://platform.claude.com/docs/en/manage-claude/api-keys#key-types) or a user’s sign-in | A `user_actor`, with the account’s `user_id` and `email_address` |
| A workspace key | An `api_actor`, with the key’s `api_key_id` |
| A service account | A `service_account_actor`, with its `service_account_id` |

A `user_actor` identifies the account, not the person who wrote the prompt. `email_address` is always `null` in an organization with no parent organization, and it can be `null` in others.

</Where>

<Where cloud="aws" label="Claude Platform on AWS">

The sender is a `federated_actor`, which names the AWS caller:

| Field | What it holds |
| ----- | ----- |
| `provider.signed_principal` | The IAM principal’s ARN, which AWS signs. |
| `subject` | The caller’s identifier. If it’s a role session’s ARN, the caller might have chosen the session name. |

</Where>

<Where cloud="gcp" label="Claude Models on Google Cloud (Anthropic managed)">

The sender is a `federated_actor`, which names the Google Cloud caller:

| Field | What it holds |
| ----- | ----- |
| `subject` | The caller’s identifier |
| `provider.project_number` | The project’s number |

</Where>

To find the person who wrote the prompt, use your own logs (see [Log message IDs](https://platform.claude.com/docs/en/manage-claude/enterprise-frontier-safeguards/flagged-cases#log-message-ids)).

### Limits on message reads

<Where cloud="claude" label="Claude Platform">

An access token can read a message only if one of your Safety Cases lists it.

Whether you can read a message that you sent with a [user profile](https://platform.claude.com/docs/en/manage-claude/user-profiles) depends on the credential:

* **An access token** can’t read such a message. That request returns a 404 error. Anthropic writes the message’s [Transcript file](https://platform.claude.com/docs/en/manage-claude/enterprise-frontier-safeguards/safety-case-files#transcript) to the workspace’s [Case bucket](https://platform.claude.com/docs/en/manage-claude/enterprise-frontier-safeguards/faq#glossary), if it has one.
* **Some Enterprise Admin API keys** can read such a message in some organizations (see [Get access](https://platform.claude.com/docs/en/manage-claude/enterprise-frontier-safeguards/safety-cases-api#get-access)).

With a key that can read such a message, what you send in the `anthropic-user-profile-id` header depends on the message:

* **A message with a user profile:** Send the user profile’s ID. A missing ID or another user profile’s ID returns a 404 error.
* **Any other message:** Leave the header out. A read that sends an ID returns a 404 error.

</Where>

<Where cloud="aws gcp" label="Claude Platform on AWS or Claude Models on Google Cloud (Anthropic managed)">

These limits apply to every read:

* **Listed messages:** You can read a message only if one of your Safety Cases lists it.
* **User profiles:** You can’t read a message that you sent with a user profile. If the workspace has a Case bucket, use the message’s [Transcript file](https://platform.claude.com/docs/en/manage-claude/enterprise-frontier-safeguards/safety-case-files#transcript) in that bucket.
* **Rate limit:** Your organization can send 40 message reads per minute. Reads over that limit return a 429 error.

Leave the `anthropic-user-profile-id` header out of every message read, because a read that sends it fails.

</Where>

## Respond to a Safety Case

After you investigate a Safety Case, respond to tell Anthropic what you found. [Respond to a Safety Case](https://platform.claude.com/docs/en/manage-claude/enterprise-frontier-safeguards/flagged-cases#respond-to-a-case) says what a response confirms, and [If you don’t respond](https://platform.claude.com/docs/en/manage-claude/enterprise-frontier-safeguards/flagged-cases#if-you-dont-respond) says what happens without one.

<Warning>
  A response closes the Safety Case, so you can’t change your response later.
</Warning>

Send one request within 7 calendar days of the Safety Case’s `created_at`:

<CodeGroup>
  ```bash cURL
  curl --fail-with-body -sS \
    "https://api.anthropic.com/v1/compliance/review/cases/rvc_01Hq3Zt8KpWv5NcR2yLbXs7D/respond" \
    -H "x-api-key: $ANTHROPIC_ADMIN_KEY" \
    -H "anthropic-version: 2026-10-21" \
    -H "content-type: application/json" \
    -d '{
      "determination": "violation",
      "policy_categories": ["cyber"]
    }'
  ```

  ```bash CLI
  ANTHROPIC_API_KEY="$ANTHROPIC_ADMIN_KEY" ant beta:compliance:review:cases respond \
    --case-id rvc_01Hq3Zt8KpWv5NcR2yLbXs7D \
    --determination violation \
    --policy-category cyber
  ```

  ```python Python
  client = anthropic.Anthropic(api_key=os.environ["ANTHROPIC_ADMIN_KEY"])

  case = client.beta.compliance.review.cases.respond(
      "rvc_01Hq3Zt8KpWv5NcR2yLbXs7D",
      determination="violation",
      policy_categories=["cyber"],
  )

  print(case.status.type)
  ```

  ```typescript TypeScript
  const client = new Anthropic({ apiKey: process.env.ANTHROPIC_ADMIN_KEY });

  const reviewCase = await client.beta.compliance.review.cases.respond(
    "rvc_01Hq3Zt8KpWv5NcR2yLbXs7D",
    { determination: "violation", policy_categories: ["cyber"] }
  );

  console.log(reviewCase.status.type);
  ```

  ```csharp C#
  using Anthropic.Models.Beta.Compliance.Review.Cases;

  AnthropicClient client = new() { ApiKey = Environment.GetEnvironmentVariable("ANTHROPIC_ADMIN_KEY") };

  var reviewCase = await client.Beta.Compliance.Review.Cases.Respond(
      "rvc_01Hq3Zt8KpWv5NcR2yLbXs7D",
      new()
      {
          Determination = BetaComplianceReviewDetermination.Violation,
          PolicyCategories = [BetaComplianceReviewViolatedPolicyCategory.Cyber],
      }
  );

  Console.WriteLine(reviewCase.Status.Type.Raw());
  ```

  ```go Go
  client := anthropic.NewClient(option.WithAPIKey(os.Getenv("ANTHROPIC_ADMIN_KEY")))

  reviewCase, err := client.Beta.Compliance.Review.Cases.Respond(
  	context.Background(),
  	"rvc_01Hq3Zt8KpWv5NcR2yLbXs7D",
  	anthropic.BetaComplianceReviewCaseRespondParams{
  		Determination: anthropic.BetaComplianceReviewDeterminationViolation,
  		PolicyCategories: []anthropic.BetaComplianceReviewViolatedPolicyCategory{
  			anthropic.BetaComplianceReviewViolatedPolicyCategoryCyber,
  		},
  	},
  )
  if err != nil {
  	log.Fatal(err)
  }

  fmt.Println(reviewCase.Status.Type)
  ```

  ```java Java
  import com.anthropic.models.beta.compliance.review.cases.BetaComplianceReviewDetermination;
  import com.anthropic.models.beta.compliance.review.cases.BetaComplianceReviewViolatedPolicyCategory;
  import com.anthropic.models.beta.compliance.review.cases.CaseRespondParams;

  void main() {
      AnthropicClient client = AnthropicOkHttpClient.builder()
          .apiKey(System.getenv("ANTHROPIC_ADMIN_KEY"))
          .build();

      var params = CaseRespondParams.builder()
          .caseId("rvc_01Hq3Zt8KpWv5NcR2yLbXs7D")
          .determination(BetaComplianceReviewDetermination.VIOLATION)
          .addPolicyCategory(BetaComplianceReviewViolatedPolicyCategory.CYBER)
          .build();
      var reviewCase = client.beta().compliance().review().cases().respond(params);

      IO.println(reviewCase.status().type());
  }
  ```

  ```php PHP
  $client = new Client(apiKey: getenv('ANTHROPIC_ADMIN_KEY') ?: null);

  $case = $client->beta->compliance->review->cases->respond(
      'rvc_01Hq3Zt8KpWv5NcR2yLbXs7D',
      determination: 'violation',
      policyCategories: ['cyber'],
  );

  echo $case->status->type, PHP_EOL;
  ```

  ```ruby Ruby
  client = Anthropic::Client.new(api_key: ENV.fetch("ANTHROPIC_ADMIN_KEY"))

  review_case = client.beta.compliance.review.cases.respond(
    "rvc_01Hq3Zt8KpWv5NcR2yLbXs7D",
    determination: :violation,
    policy_categories: [:cyber]
  )

  puts review_case.status.type
  ```

  ```rust Rust
  use anthropic::{
      ClientBuilder,
      types::beta::compliance::review::cases::{
          BetaComplianceReviewDetermination, BetaComplianceReviewViolatedPolicyCategory,
          CaseRespondParams,
      },
  };

  #[tokio::main]
  async fn main() -> anyhow::Result<()> {
      let admin_key = std::env::var("ANTHROPIC_ADMIN_KEY")?;
      let client = ClientBuilder::from_env().api_key(admin_key).build()?;

      let review = client.beta().compliance().review();
      let params = CaseRespondParams::builder()
          .case_id("rvc_01Hq3Zt8KpWv5NcR2yLbXs7D")
          .determination(BetaComplianceReviewDetermination::Violation)
          .policy_categories([BetaComplianceReviewViolatedPolicyCategory::Cyber])
          .build();
      let case = review.cases().respond(params).await?;

      println!("{}", case.status.kind());
      Ok(())
  }
  ```
</CodeGroup>

`determination` is required, `policy_categories` is required with `violation`, and `verdicts` is optional:

| Field | What to send |
| ----- | ----- |
| `determination` | `violation` or `no_violation`, for the Safety Case as a whole |
| `policy_categories` | With `violation`, one to four categories that you confirmed, such as `cyber`, or `other` if none fits. `benign` and `undetermined` return a 400 error. With `no_violation`, leave it out or send an empty list. |
| `verdicts` | To judge messages separately, a list with an `item_id`, a `determination`, and a `policy_category` (a category or `null`, and always `null` with `no_violation`) for each. |

A 200 response returns the closed Safety Case, with `status.reason.type` set to `responded`. That confirms that Anthropic has received your response.

Anthropic counts the first response, whether it arrives through the API or as a file:

| What you send next | What the API returns |
| ----- | ----- |
| The same response again | A 200 response. Nothing changes, so it’s safe to retry. |
| Any other valid response to a closed Safety Case | A 400 error with `error.details.error_code` set to `case_closed`. |

## Availability

The Safety Cases API is in beta on every model.

### API support

#### Claude API, [Claude Platform on AWS](https://platform.claude.com/docs/en/build-with-claude/claude-platform-on-aws), [Claude Models on Google Cloud (Anthropic managed)](https://platform.claude.com/docs/en/build-with-claude/claude-models-on-google-cloud/anthropic-managed)

| API | Status | Models |
| ----- | ----- | ----- |
| [Messages API](https://platform.claude.com/docs/en/build-with-claude/working-with-messages) | Beta | [All models](https://platform.claude.com/docs/en/models/overview) |