---
title: Use a customer-managed key
url: https://platform.claude.com/docs/en/manage-claude/enterprise-frontier-safeguards/customer-managed-keys
description: Encrypt your data using a key you hold in your own key management service.
---

<Warning>
  Enterprise Frontier Safeguards is in beta. It’s available under your agreement with Anthropic, such as the Internal use only terms, the [Commercial Terms of Service](https://www.anthropic.com/legal/commercial-terms), and the [Service Specific Terms](https://www.anthropic.com/legal/service-specific-terms).
</Warning>

With a customer-managed key (CMEK), Anthropic encrypts your data using a key that you hold in your own key management service: AWS KMS, Google Cloud KMS, or Azure Key Vault. Within about an hour of [disabling your key](https://platform.claude.com/docs/en/manage-claude/enterprise-frontier-safeguards/customer-managed-keys#revoke-your-key), Anthropic can no longer decrypt data your key protects.

In the Claude Console, you attach your key to each [workspace](https://platform.claude.com/docs/en/manage-claude/workspaces) that uses it, and get access through [Enterprise Frontier Safeguards](https://platform.claude.com/docs/en/manage-claude/enterprise-frontier-safeguards/overview) (EFS) or [Enterprise Data Controls](https://platform.claude.com/docs/en/manage-claude/enterprise-frontier-safeguards/overview#enterprise-data-controls).

## Before you attach a key

You need to be an Organization Admin to attach keys.

Your organization also needs access to customer-managed keys. To get access with EFS, follow the “Get access” section of [Set up Enterprise Frontier Safeguards on Claude Platform](https://platform.claude.com/docs/en/manage-claude/enterprise-frontier-safeguards/setup-console#get-access). To get access without EFS, contact your Anthropic account team, as [Who can use CMEK](https://platform.claude.com/docs/en/manage-claude/cmek#availability) describes. You can also [apply for Enterprise Data Controls](https://platform.claude.com/docs/en/manage-claude/enterprise-frontier-safeguards/apply).

Attaching a key to a workspace can turn on [Access Transparency](https://platform.claude.com/docs/en/manage-claude/access-transparency#access-transparency-with-customer-managed-keys) for that workspace. You can’t turn Access Transparency off.

A key turns off some features, and [attaching a key is permanent](https://platform.claude.com/docs/en/manage-claude/enterprise-frontier-safeguards/customer-managed-keys#attach-a-customer-managed-key), so Anthropic recommends reading these parts of the customer-managed encryption keys guide first:

* [What changes with a key](https://platform.claude.com/docs/en/manage-claude/cmek-coverage-claude-platform#turned-off-or-changed): the features a key turns off.
* [What a key covers](https://platform.claude.com/docs/en/manage-claude/cmek-coverage-claude-platform#encrypted-with-your-key): what your key encrypts.
* [What revoking a key means](https://platform.claude.com/docs/en/manage-claude/cmek-key-lifecycle#what-each-action-does): what revoking or disabling your key does. You can’t undo deleting your key.

### If you use customer-owned storage

A workspace that uses both customer-owned storage and a customer-managed key has two separate keys:

| Key | Where it’s created | What it does |
| ----- | ----- | ----- |
| Your bucket’s key | With your bucket, when you [create the bucket and roles](https://platform.claude.com/docs/en/manage-claude/enterprise-frontier-safeguards/external-storage#create-the-bucket-and-roles) | Encrypts your bucket. |
| Your customer-managed key | In your key management service, following the guides later on this page | Encrypts your data. It’s the key you attach to a workspace. |

Don’t use the same key for both. Which keys encrypt what’s in your bucket depends on the type of data:

* **Sealed Safety Data:** Anthropic encrypts the content under your customer-managed key before writing it to your bucket, and your storage service encrypts the stored object again under your bucket’s key. Once your customer-managed key stops working, Anthropic can’t decrypt that stored content, whatever happens to your bucket’s key.
* **Transcripts and Safety Cases:** Only your bucket’s key encrypts them.

## Attach a customer-managed key

<Warning>
  Attaching a key is permanent. You can’t detach the key or swap it for a different one. Rotating the key material within the same key is supported. On Claude Platform, the workspace can’t switch to **Legacy ZDR**, and you create a new workspace to use a different key.
</Warning>

<Steps>
  <Step title="Create and register your key">
    Follow the guide for your key management service to create your key and register it with Anthropic, then come back here to attach it.

    * [AWS KMS](https://platform.claude.com/docs/en/manage-claude/cmek-aws-kms)
    * [Google Cloud KMS](https://platform.claude.com/docs/en/manage-claude/cmek-google-cloud-kms)
    * [Azure Key Vault](https://platform.claude.com/docs/en/manage-claude/cmek-azure-key-vault)
  </Step>

  <Step title="Attach your key">
    Attach your key before the workspace serves traffic, because the key can take up to a day to take effect on a workspace that already does.

    If the workspace will use customer-owned storage, first [connect a storage destination](https://platform.claude.com/docs/en/manage-claude/enterprise-frontier-safeguards/external-storage) to your organization under **Storage destinations**. If it uses EFS, follow the steps in [Set up Enterprise Frontier Safeguards on Claude Platform](https://platform.claude.com/docs/en/manage-claude/enterprise-frontier-safeguards/setup-console).

    To attach your key, follow these steps for each workspace that will use it:

    1. Go to the [Data retention](https://platform.claude.com/data-controls/retention) page in the Claude Console and select the workspace at the top.
    2. Select your key under **Encryption key** and save.

    If the workspace uses Anthropic-managed storage, there’s nothing more to do.

    To set up a key on Claude Platform on AWS, follow the steps in [Set up CMEK on Claude Platform on AWS](https://platform.claude.com/docs/en/manage-claude/cmek-claude-platform-on-aws).

    To set up a key on Claude Models on Google Cloud (Anthropic managed), [open the Claude Console](https://platform.claude.com/docs/en/manage-claude/enterprise-frontier-safeguards/setup-claude-models-on-google-cloud-anthropic-managed#before-you-begin) from the Google Cloud console. Then, follow the steps for your own key in [Add cloud resources](https://platform.claude.com/docs/en/manage-claude/enterprise-frontier-safeguards/setup-claude-models-on-google-cloud-anthropic-managed#add-cloud-resources). You need `roles/claude.admin` instead of Organization Admin. You don’t need a bucket to use a key.
  </Step>
</Steps>

## Revoke your key

On Claude Platform, once your key has [taken effect](https://platform.claude.com/docs/en/manage-claude/cmek-how-it-works#when-your-key-takes-effect), requests to the workspace start failing up to an hour after you revoke or disable it. Within about an hour of disabling your key, Anthropic can no longer decrypt data your key protects. A small set of records [stays outside your key](https://platform.claude.com/docs/en/manage-claude/cmek-data-retention#limited-preservation-outside-your-key). Revoking or disabling your key doesn’t delete data or undo reads that have already happened.

Before you revoke your key, read [what revoking means and what can’t be undone](https://platform.claude.com/docs/en/manage-claude/cmek-key-lifecycle#what-each-action-does). For what happens to your requests and who’s told, see [If your key stops working](https://platform.claude.com/docs/en/manage-claude/enterprise-frontier-safeguards/customer-managed-keys#if-your-key-stops-working).

## If your key stops working

The following table shows what happens on Claude Platform when a workspace can’t use your key, and what to do about it.

| Event | Requests | Your data | Who’s told | What to do |
| ----- | ----- | ----- | ----- | ----- |
| Your key is revoked or disabled | If your key has taken effect, requests can keep succeeding for up to an hour. After that, requests to the workspace fail. | Once your key stops working, Anthropic can’t decrypt what your key protects until you re-enable your key or restore Anthropic’s access to the key. You can’t undo deleting your key. | Anthropic usually emails the members of your organization who can manage encryption keys. On Claude Models on Google Cloud (Anthropic managed) and Claude Platform on AWS, Anthropic instead usually emails the person who completed your organization’s setup. | Re-enable your key, or restore Anthropic’s access to it. Requests that failed in the meantime aren’t retried, and retention periods keep running. See [what comes back when you re-enable a key](https://platform.claude.com/docs/en/manage-claude/cmek-key-lifecycle#restore-access). |
| Your key management service can’t be reached | Can keep succeeding for up to an hour. After that, requests to the workspace fail. On the Messages API, they return a [503 error with the code `cmek_key_unreachable`](https://platform.claude.com/docs/en/manage-claude/cmek-key-lifecycle#unreachable-key), and you can retry them. The Message Batches API retries them for you until your key is available or the batch expires. | What’s already stored is unchanged. Once your key stops working, Anthropic can’t decrypt what your key protects until your key management service can be reached again. Records Anthropic can’t encrypt during the outage aren’t kept. | No one. | Restore access to your key management service. |

If the workspace also uses customer-owned storage, see [If your bucket stops working](https://platform.claude.com/docs/en/manage-claude/enterprise-frontier-safeguards/external-storage-manage#if-your-bucket-stops-working).

## Rotate or replace your key

You can rotate the key material within the same key without changing anything in the Claude Console.

On Claude Platform, to use a different key, create a new workspace with the new key and move your traffic to it, because [attaching a key is permanent](https://platform.claude.com/docs/en/manage-claude/enterprise-frontier-safeguards/customer-managed-keys#attach-a-customer-managed-key).

## Next steps

<CardGroup cols={2}>
  <Card title="Set up Enterprise Frontier Safeguards on Claude Platform" icon="settings" href="https://platform.claude.com/docs/en/manage-claude/enterprise-frontier-safeguards/setup-console">
    For a workspace on EFS, attach your key, then check your setup.
  </Card>

  <Card title="Set up customer-owned storage" icon="database" href="https://platform.claude.com/docs/en/manage-claude/enterprise-frontier-safeguards/external-storage">
    Keep your Sealed Safety Data in storage in your own cloud account.
  </Card>

  <Card title="Customer-managed encryption keys" icon="book" href="https://platform.claude.com/docs/en/manage-claude/cmek">
    What a key covers, what it turns off, and what revoking it means.
  </Card>
</CardGroup>
